---
title: Adaptive thinking
url: https://platform.claude.com/docs/en/build-with-claude/thinking/adaptive
description: Claude determines for each request whether to think and how much. Steer it with effort and with your prompt.
featureMetadata:
  status: stable
  zdr:
    eligibility: eligible
    note: Restrictions apply to [Covered Models](https://platform.claude.com/docs/en/manage-claude/api-and-data-retention#model-specific-data-retention-requirements).
  supportedModels:
    - claude-fable-5-2
    - claude-mythos-5-2
    - claude-fable-5-1
    - claude-mythos-5-1
    - claude-fable-5
    - claude-mythos-5
    - claude-mythos-preview
    - claude-opus-5-6
    - claude-opus-5-5
    - claude-opus-5
    - claude-sonnet-5-6
    - claude-sonnet-5-5
    - claude-sonnet-5
    - claude-haiku-5-5
    - claude-opus-4-8
    - claude-opus-4-7
    - claude-opus-4-6
    - claude-sonnet-4-6
  supportedPlatforms:
    Claude API: stable
    Amazon Bedrock: stable
    Amazon Bedrock (bedrock-runtime): stable
    Claude Platform on AWS: stable
    Claude Models on Google Cloud (Anthropic managed): stable
    Claude Models on Google Cloud (Google managed): stable
    Microsoft Foundry: stable
---

Let Claude help you with this page

Add to my project:

```text
/claude-api use adaptive thinking in this project, as https://platform.claude.com/docs/en/build-with-claude/thinking/adaptive describes
```

Explain it:

```text
Read https://platform.claude.com/docs/en/build-with-claude/thinking/adaptive and explain how to steer adaptive thinking for my app
```

Adaptive thinking is how Claude thinks: for each request, it determines whether to think and for how long. You set no token budget, so hard requests get the reasoning that they need and routine ones stay fast. It suits traffic that mixes both, and agent work where the need changes from step to step.

## When to adjust adaptive thinking

Adjust adaptive thinking when you:

* See long reasoning on requests that don’t need it
* Get a fast, shallow answer to a request that needed care
* Have a conversation where only some turns are hard
* Call a model that answers without thinking unless you ask

By default, Claude thinks as much as the request and the model’s default effort call for. Keep that until your own tests show too much or too little thinking. Use [per-message effort](https://platform.claude.com/docs/en/build-with-claude/effort-per-message) when the right depth changes partway through a cached conversation.

## What adaptive thinking does

With adaptive thinking, Claude weighs how complex the input is and whether reasoning would improve the answer. A factual question can get no thinking block at all, and a multistep problem gets a long one. In one test at the default effort, a question about a capital city took 0–6 thinking tokens. A pricing problem with two options took 90–163.

Adaptive thinking starts over for every request. In a tool loop, Claude can think before the first call, after any result, or not at all. Your code has to handle responses with and without thinking blocks.

## Use adaptive thinking

Set `thinking` to `{"type": "adaptive"}`. The same request then works on models that think by default and on models that think only when asked.

<CodeGroup>
  ```bash cURL wrap
  # The token comes from ant auth login. A workload or key holder sends its own credential.
  curl https://api.anthropic.com/v1/messages \
    -H "Authorization: Bearer $(ant auth print-credentials --access-token)" \
    -H "anthropic-version: 2026-10-21" \
    -H "content-type: application/json" \
    -d '{
      "model": "claude-opus-5-6",
      "max_tokens": 16000,
      "thinking": {"type": "adaptive"},
      "messages": [{
        "role": "user",
        "content": "Our nightly job fails on the last day of some months, but not all. It adds one month to the current date. What is the likely bug?"
      }]
    }'
  ```

  ```bash CLI
  ant messages create <<'YAML'
  model: claude-opus-5-6
  max_tokens: 16000
  thinking:
    type: adaptive
  messages:
    - role: user
      content: >-
        Our nightly job fails on the last day of some months, but
        not all. It adds one month to the current date. What is the
        likely bug?
  YAML
  ```

  ```python Python
  client = anthropic.Anthropic()

  prompt = (
      "Our nightly job fails on the last day of some months, but "
      "not all. It adds one month to the current date. What is the "
      "likely bug?"
  )

  response = client.messages.create(
      model="claude-opus-5-6",
      max_tokens=16000,
      thinking={"type": "adaptive"},
      messages=[{"role": "user", "content": prompt}],
  )

  for block in response.content:
      if block.type == "text":
          print(block.text)
  ```

  ```typescript TypeScript
  const client = new Anthropic();

  const prompt =
    "Our nightly job fails on the last day of some months, but " +
    "not all. It adds one month to the current date. What is the " +
    "likely bug?";

  const response = await client.messages.create({
    model: "claude-opus-5-6",
    max_tokens: 16000,
    thinking: { type: "adaptive" },
    messages: [{ role: "user", content: prompt }]
  });

  for (const block of response.content) {
    if (block.type === "text") {
      console.log(block.text);
    }
  }
  ```

  ```csharp C#
  AnthropicClient client = new();

  var prompt =
      "Our nightly job fails on the last day of some months, but "
      + "not all. It adds one month to the current date. What is the "
      + "likely bug?";

  var response = await client.Messages.Create(new MessageCreateParams
  {
      Model = Model.ClaudeOpus5_6,
      MaxTokens = 16000,
      Thinking = new ThinkingConfigAdaptive(),
      Messages = [new UserMessageParam { Content = prompt }],
  });

  foreach (var block in response.Content)
  {
      if (block.TryPickText(out var text))
      {
          Console.WriteLine(text.Text);
      }
  }
  ```

  ```go Go
  client := anthropic.NewClient()

  prompt := "Our nightly job fails on the last day of some months, but " +
  	"not all. It adds one month to the current date. What is the " +
  	"likely bug?"

  ctx := context.Background()
  response, err := client.Messages.New(ctx, anthropic.MessageNewParams{
  	Model:     anthropic.ModelClaudeOpus5_6,
  	MaxTokens: 16000,
  	Thinking: anthropic.ThinkingConfigParamUnion{
  		OfAdaptive: &anthropic.ThinkingConfigAdaptiveParam{},
  	},
  	Messages: []anthropic.MessageParam{
  		anthropic.NewUserMessage(anthropic.NewTextBlock(prompt)),
  	},
  })
  if err != nil {
  	log.Fatal(err)
  }

  for _, block := range response.Content {
  	if text, ok := block.AsAny().(anthropic.TextBlock); ok {
  		fmt.Println(text.Text)
  	}
  }
  ```

  ```java Java
  AnthropicClient client = AnthropicOkHttpClient.fromEnv();

  String prompt = "Our nightly job fails on the last day of some months, "
      + "but not all. It adds one month to the current date. What is the "
      + "likely bug?";

  MessageCreateParams params = MessageCreateParams.builder()
      .model(Model.CLAUDE_OPUS_5_6)
      .maxTokens(16000L)
      .thinking(ThinkingConfigAdaptive.builder().build())
      .addUserMessage(prompt)
      .build();

  Message response = client.messages().create(params);

  for (var block : response.content()) {
      block.text().ifPresent(text -> IO.println(text.text()));
  }
  ```

  ```php PHP
  $client = new Client();

  $prompt = 'Our nightly job fails on the last day of some months, but '
      . 'not all. It adds one month to the current date. What is the '
      . 'likely bug?';

  $response = $client->messages->create(
      model: Model::CLAUDE_OPUS_5_6,
      maxTokens: 16000,
      thinking: ['type' => 'adaptive'],
      messages: [['role' => 'user', 'content' => $prompt]],
  );

  foreach ($response->content as $block) {
      if ($block instanceof \Anthropic\Messages\TextBlock) {
          echo $block->text, PHP_EOL;
      }
  }
  ```

  ```ruby Ruby
  client = Anthropic::Client.new

  prompt = "Our nightly job fails on the last day of some months, but " \
    "not all. It adds one month to the current date. What is the " \
    "likely bug?"

  response = client.messages.create(
    model: Anthropic::Model::CLAUDE_OPUS_5_6,
    max_tokens: 16_000,
    thinking: {type: :adaptive},
    messages: [{role: "user", content: prompt}]
  )

  response.content.each do |block|
    puts block.text if block.is_a?(Anthropic::Models::TextBlock)
  end
  ```

  ```rust Rust
  let client = Client::from_env()?;

  let prompt = "Our nightly job fails on the last day of some months, but \
      not all. It adds one month to the current date. What is the \
      likely bug?";

  let params = MessageCreateParams::builder()
      .model(Model::ClaudeOpus5_6)
      .max_tokens(16_000)
      .messages([MessageParam::user(prompt)])
      .thinking(ThinkingConfigAdaptive::new())
      .build();
  let response = client.messages().create(params).await?;

  // text() joins the text blocks and skips the other block types
  println!("{}", response.text());
  ```
</CodeGroup>

## Set how readily Claude thinks

Set [effort](https://platform.claude.com/docs/en/build-with-claude/effort) first, because it’s the main control. Each level changes how often Claude thinks and how deeply. No level guarantees a thinking block.

| Effort | How Claude thinks |
| ----- | ----- |
| `low` | As little as possible. It skips thinking where speed matters most. |
| `medium` | A moderate amount. It can skip thinking on routine questions. |
| `high` | On most requests that gain from it, and deeply on complex ones. |
| `xhigh` | More readily and more deeply than at `high`, for long exploration. |
| `max` | The most readily and the most deeply, with no limit on length apart from `max_tokens`. |

## Steer thinking from the prompt

Add guidance when Claude still thinks too little or too much at the level that you chose. A line in the system prompt applies to every turn. This one asks for more thinking.

```text System wrap
This task involves multistep reasoning. Think carefully before responding.
```

This one asks for less.<sup>[1](https://platform.claude.com/docs/en/build-with-claude/thinking/adaptive#user-content-fn-less)</sup>

```text System wrap
Thinking adds latency and should only be used when it will meaningfully improve answer quality, typically for problems that require multistep reasoning. When in doubt, respond directly.
```

To steer one turn, end the user message with `Please think hard before responding.` or `Answer directly without deliberating.` The cached prompt stays as it is.

When you ask for only a number at `low` or `medium` effort, Claude Opus 5.6 occasionally skips steps and miscalculates. To prevent that, [have the model work out calculations](https://platform.claude.com/docs/en/build-with-claude/prompt-engineering/prompting-claude-opus-5-6#quick-calculations).

On Claude Sonnet 5.6, asking for a direct answer can cause mistakes in multistep calculations. To reduce that model’s thinking, start the conversation with the [system prompt text from its prompting guide](https://platform.claude.com/docs/en/build-with-claude/prompt-engineering/prompting-claude-sonnet-5-6#migrate-from-thinking-off).

## Check how much Claude thought

Read `thinking_tokens` in the response’s usage. Track it across a sample of real traffic to see what a change did.

```json Response
{
  "usage": {
    "output_tokens": 505,
    "output_tokens_details": {
      "thinking_tokens": 163
    }
  }
}
```

## Best practices

* **Measure before you ship:** Run the same requests with and without a change. Compare how often Claude thinks, output tokens, latency, and answer quality.
* **Prefer effort to wording:** Effort levels are calibrated, and prompts are sensitive to exact words. If one phrasing has no effect, use a more direct one. Asking for less thinking can lower quality on tasks that need it.
* **Leave room in the output limit:** At `high` effort and higher, Claude is more likely to use all of `max_tokens`.
* **Expect less thinking in long conversations:** Thinking for each request tends to drop as a conversation grows, so steer a late, hard turn from the prompt.

## Considerations

* **Fixed budgets:** Adaptive thinking takes no `budget_tokens`. To move code that sets one, follow [Extended thinking migration](https://platform.claude.com/docs/en/build-with-claude/extended-thinking/migration).
* **Forced tool calls:** When `tool_choice` forces a call, the response starts with the call and has no thinking. Some models reject [forced tool use](https://platform.claude.com/docs/en/agents-and-tools/tool-use/define-tools#forcing-tool-use).

## Learn more

<CardGroup cols={2}>
  <Card title="Work with thinking blocks" icon="book" href="https://platform.claude.com/cookbook/extended-thinking-extended-thinking">
    Use adaptive thinking, read and stream Claude’s reasoning, and count the tokens that it takes.
  </Card>

  <Card title="Use thinking with tools" icon="book" href="https://platform.claude.com/cookbook/extended-thinking-extended-thinking-with-tool-use">
    Combine adaptive thinking with one or several tool calls, and pass thinking blocks back correctly.
  </Card>
</CardGroup>

## Availability

Adaptive thinking is available on select models and eligible for zero data retention and HIPAA readiness.

### API support

* **[Messages API](https://platform.claude.com/docs/en/build-with-claude/working-with-messages)**: On by default. `thinking: {"type": "disabled"}` turns it off on models that accept that value. Where it is off by default, set `thinking` to `adaptive`.
* **[Managed Agents](https://platform.claude.com/docs/en/managed-agents/overview)**: Always on.

#### Claude API

| API | Status | Models |
| ----- | ----- | ----- |
| [Messages API](https://platform.claude.com/docs/en/build-with-claude/working-with-messages) | Available | [Claude Fable 5.2](https://platform.claude.com/docs/en/models/fable-5-2/overview), [Claude Mythos 5.2](https://platform.claude.com/docs/en/models/mythos-5-2/overview), [Claude Fable 5.1](https://platform.claude.com/docs/en/models/fable-5-1/overview), [Claude Mythos 5.1](https://platform.claude.com/docs/en/models/mythos-5-1/overview), [Claude Fable 5](https://platform.claude.com/docs/en/models/fable-5/overview), [Claude Mythos 5](https://platform.claude.com/docs/en/models/mythos-5/overview), Claude Mythos Preview, [Claude Opus 5.6](https://platform.claude.com/docs/en/models/opus-5-6/overview), [Claude Opus 5.5](https://platform.claude.com/docs/en/models/opus-5-5/overview), [Claude Opus 5](https://platform.claude.com/docs/en/models/opus-5/overview), [Claude Opus 4.8](https://platform.claude.com/docs/en/models/opus-4-8/overview), [Claude Opus 4.7](https://platform.claude.com/docs/en/models/opus-4-7/overview), [Claude Opus 4.6](https://platform.claude.com/docs/en/models/opus-4-6/overview), [Claude Sonnet 5.6](https://platform.claude.com/docs/en/models/sonnet-5-6/overview), [Claude Sonnet 5.5](https://platform.claude.com/docs/en/models/sonnet-5-5/overview), [Claude Sonnet 5](https://platform.claude.com/docs/en/models/sonnet-5/overview), [Claude Sonnet 4.6](https://platform.claude.com/docs/en/models/sonnet-4-6/overview), [Claude Haiku 5.5](https://platform.claude.com/docs/en/models/haiku-5-5/overview) |
| [Managed Agents](https://platform.claude.com/docs/en/managed-agents/overview) | Available | Claude Fable 5.2, Claude Mythos 5.2, Claude Fable 5.1, Claude Mythos 5.1, Claude Fable 5, Claude Mythos 5, Claude Mythos Preview, Claude Opus 5.6, Claude Opus 5.5, Claude Opus 5, Claude Opus 4.8, Claude Opus 4.7, Claude Opus 4.6, Claude Sonnet 5.6, Claude Sonnet 5.5, Claude Sonnet 5, Claude Sonnet 4.6, Claude Haiku 5.5 |

#### [Amazon Bedrock](https://platform.claude.com/docs/en/build-with-claude/claude-in-amazon-bedrock)

| API | Status | Models |
| ----- | ----- | ----- |
| [Messages API](https://platform.claude.com/docs/en/build-with-claude/working-with-messages) | Available | Claude Fable 5.1, Claude Mythos 5.1, Claude Fable 5, Claude Mythos 5, Claude Opus 5.5, Claude Opus 5, Claude Opus 4.8, Claude Opus 4.7, Claude Sonnet 5.5, Claude Sonnet 5, Claude Haiku 5.5 |

#### [Amazon Bedrock (bedrock-runtime)](https://platform.claude.com/docs/en/build-with-claude/claude-on-amazon-bedrock-legacy)

| API | Status | Models |
| ----- | ----- | ----- |
| [Messages API](https://platform.claude.com/docs/en/build-with-claude/working-with-messages) | Available | Claude Fable 5.2, Claude Mythos 5.2, Claude Fable 5.1, Claude Mythos 5.1, Claude Fable 5, Claude Opus 5.6, Claude Opus 5.5, Claude Opus 5, Claude Opus 4.8, Claude Opus 4.7, Claude Opus 4.6, Claude Sonnet 5.6, Claude Sonnet 5.5, Claude Sonnet 5, Claude Sonnet 4.6, Claude Haiku 5.5 |

#### [Claude Platform on AWS](https://platform.claude.com/docs/en/build-with-claude/claude-platform-on-aws)

| API | Status | Models |
| ----- | ----- | ----- |
| [Messages API](https://platform.claude.com/docs/en/build-with-claude/working-with-messages) | Available | Claude Fable 5.2, Claude Fable 5.1, Claude Fable 5, Claude Opus 5.6, Claude Opus 5.5, Claude Opus 5, Claude Opus 4.8, Claude Opus 4.7, Claude Opus 4.6, Claude Sonnet 5.6, Claude Sonnet 5.5, Claude Sonnet 5, Claude Sonnet 4.6, Claude Haiku 5.5 |
| [Managed Agents](https://platform.claude.com/docs/en/managed-agents/overview) | Available | Claude Fable 5.2, Claude Fable 5.1, Claude Fable 5, Claude Opus 5.6, Claude Opus 5.5, Claude Opus 5, Claude Opus 4.8, Claude Opus 4.7, Claude Opus 4.6, Claude Sonnet 5.6, Claude Sonnet 5.5, Claude Sonnet 5, Claude Sonnet 4.6, Claude Haiku 5.5 |

#### [Claude Models on Google Cloud (Anthropic managed)](https://platform.claude.com/docs/en/build-with-claude/claude-models-on-google-cloud/anthropic-managed)

| API | Status | Models |
| ----- | ----- | ----- |
| [Messages API](https://platform.claude.com/docs/en/build-with-claude/working-with-messages) | Available | Claude Fable 5.2, Claude Mythos 5.2, Claude Fable 5.1, Claude Mythos 5.1, Claude Fable 5, Claude Mythos 5, Claude Opus 5.6, Claude Opus 5.5, Claude Opus 5, Claude Opus 4.8, Claude Opus 4.7, Claude Opus 4.6, Claude Sonnet 5.6, Claude Sonnet 5.5, Claude Sonnet 5, Claude Sonnet 4.6, Claude Haiku 5.5 |
| [Managed Agents](https://platform.claude.com/docs/en/managed-agents/overview) | Available | Claude Fable 5.2, Claude Mythos 5.2, Claude Fable 5.1, Claude Mythos 5.1, Claude Fable 5, Claude Mythos 5, Claude Opus 5.6, Claude Opus 5.5, Claude Opus 5, Claude Opus 4.8, Claude Opus 4.7, Claude Opus 4.6, Claude Sonnet 5.6, Claude Sonnet 5.5, Claude Sonnet 5, Claude Sonnet 4.6, Claude Haiku 5.5 |

#### [Claude Models on Google Cloud (Google managed)](https://platform.claude.com/docs/en/build-with-claude/claude-models-on-google-cloud/google-managed), [Microsoft Foundry (hosted on Anthropic)](https://platform.claude.com/docs/en/build-with-claude/claude-in-microsoft-foundry)

| API | Status | Models |
| ----- | ----- | ----- |
| [Messages API](https://platform.claude.com/docs/en/build-with-claude/working-with-messages) | Available | Claude Fable 5.2, Claude Mythos 5.2, Claude Fable 5.1, Claude Mythos 5.1, Claude Fable 5, Claude Mythos 5, Claude Opus 5.6, Claude Opus 5.5, Claude Opus 5, Claude Opus 4.8, Claude Opus 4.7, Claude Opus 4.6, Claude Sonnet 5.6, Claude Sonnet 5.5, Claude Sonnet 5, Claude Sonnet 4.6, Claude Haiku 5.5 |

#### [Microsoft Foundry (hosted on Azure)](https://platform.claude.com/docs/en/build-with-claude/claude-in-microsoft-foundry)

| API | Status | Models |
| ----- | ----- | ----- |
| [Messages API](https://platform.claude.com/docs/en/build-with-claude/working-with-messages) | Available | Claude Opus 5.5, Claude Opus 5, Claude Opus 4.8, Claude Sonnet 5.6, Claude Sonnet 5.5, Claude Sonnet 5, Claude Haiku 5.5 |

### Data handling

[Data handling overview](https://platform.claude.com/docs/en/manage-claude/api-and-data-retention#feature-eligibility)

| Item | Zero data retention | HIPAA |
| ----- | ----- | ----- |
| Status | Eligible (restrictions apply to [Covered Models](https://platform.claude.com/docs/en/manage-claude/api-and-data-retention#model-specific-data-retention-requirements)) | Eligible |

Applicable endpoints:

* `/v1/messages`

For each model’s default, see [Thinking configuration](https://platform.claude.com/docs/en/build-with-claude/thinking/reference/configuration).

## Footnotes

1. On Claude Fable 5.2, Claude Sonnet 5.5, and Claude Haiku 5.5, a prompt doesn’t reliably reduce thinking. Lower [effort](https://platform.claude.com/docs/en/build-with-claude/effort) instead. [↩](https://platform.claude.com/docs/en/build-with-claude/thinking/adaptive#user-content-fnref-less)