---
title: Interleaved thinking
url: https://platform.claude.com/docs/en/build-with-claude/thinking/interleaved
description: Claude thinks between tool calls, so that each step builds on what the last result showed.
featureMetadata:
  betaHeader: interleaved-thinking-2025-05-14
  zdr:
    eligibility: eligible
    note: Restrictions apply to [Covered Models](https://platform.claude.com/docs/en/manage-claude/api-and-data-retention#model-specific-data-retention-requirements).
  supportedModels:
    - claude-fable-5-2
    - claude-mythos-5-2
    - claude-fable-5-1
    - claude-mythos-5-1
    - claude-fable-5
    - claude-mythos-5
    - claude-mythos-preview
    - claude-opus-5-6
    - claude-opus-5-5
    - claude-opus-5
    - claude-sonnet-5-6
    - claude-sonnet-5-5
    - claude-sonnet-5
    - claude-haiku-5-5
    - claude-haiku-4-5-20251001
    - claude-opus-4-8
    - claude-opus-4-7
    - claude-opus-4-6
    - claude-sonnet-4-6
    - claude-opus-4-5-20251101
  supportedPlatforms:
    Claude API:
      availability: stable
      note: Claude Opus 4.5 and Claude Haiku 4.5 interleave only with the deprecated extended thinking and the beta. See [Interleaving by model](https://platform.claude.com/docs/en/build-with-claude/extended-thinking/reference#interleaving-by-model).
    Amazon Bedrock:
      availability: stable
      note: Claude Opus 4.5 and Claude Haiku 4.5 interleave only with the deprecated extended thinking and the beta. See [Interleaving by model](https://platform.claude.com/docs/en/build-with-claude/extended-thinking/reference#interleaving-by-model).
    Amazon Bedrock (bedrock-runtime):
      availability: stable
      note: Claude Opus 4.5 and Claude Haiku 4.5 interleave only with the deprecated extended thinking and the beta. See [Interleaving by model](https://platform.claude.com/docs/en/build-with-claude/extended-thinking/reference#interleaving-by-model).
    Claude Platform on AWS:
      availability: stable
      note: Claude Opus 4.5 and Claude Haiku 4.5 interleave only with the deprecated extended thinking and the beta. See [Interleaving by model](https://platform.claude.com/docs/en/build-with-claude/extended-thinking/reference#interleaving-by-model).
    Claude Models on Google Cloud (Anthropic managed):
      availability: stable
      note: Claude Opus 4.5 and Claude Haiku 4.5 interleave only with the deprecated extended thinking and the beta. See [Interleaving by model](https://platform.claude.com/docs/en/build-with-claude/extended-thinking/reference#interleaving-by-model).
    Claude Models on Google Cloud (Google managed):
      availability: stable
      note: Claude Opus 4.5 and Claude Haiku 4.5 interleave only with the deprecated extended thinking and the beta. See [Interleaving by model](https://platform.claude.com/docs/en/build-with-claude/extended-thinking/reference#interleaving-by-model).
    Microsoft Foundry:
      availability: stable
      note: Claude Opus 4.5 and Claude Haiku 4.5 interleave only with the deprecated extended thinking and the beta. See [Interleaving by model](https://platform.claude.com/docs/en/build-with-claude/extended-thinking/reference#interleaving-by-model).
---

**API support**: Usage differs by product.

* **Messages API**: On by default. Part of adaptive thinking.
* **Managed Agents**: Always on. Part of adaptive thinking, which Managed Agents sets.

Interleaved thinking is thinking that happens between tool calls. After a tool returns, Claude can reason about the result before it makes the next call or answers. Agents then adjust their plan to what they find, instead of following the plan that they started with.

## When interleaved thinking affects you

Interleaved thinking matters when you:

* Build an agent whose next step depends on what a tool returns
* See reasoning appear partway through a loop of tool calls
* Set output limits or estimate cost for a task with many tool calls

Use [progress updates](https://platform.claude.com/docs/en/build-with-claude/thinking/progress-updates) when you want a status line for users between calls and no reasoning on screen.

## What interleaved thinking does

Without interleaved thinking, Claude thinks once, at the start of its turn. With it, Claude can think again after each result. Interleaved thinking is part of [adaptive thinking](https://platform.claude.com/docs/en/build-with-claude/thinking/adaptive), so Claude determines when a result needs more thought. It changes where thinking appears, and Claude can chain tool calls with or without it.

![Two lanes: one thinks only before the first tool call, and the other also thinks after each result](https://platform.claude.com/docs/images/interleaved-thinking-lanes.svg)

Two lanes side by side, Thinking once and Interleaved thinking, in four steps. Step 1: the user asks whether product MUG-7 will sell out before a reorder lands. Step 2: in both lanes, Claude thinks, then calls get\_record for MUG-7, and the result shows a stock of 140 and weekly sales of 20, 35, and 61. Step 3: the first lane calls get\_record for supplier SUP-2 at once. The second lane first thinks that sales are climbing, so an average would be too low, and then makes the same call. The lead time is 2 weeks. Step 4: the first lane answers that stock should last the 2 weeks. The second lane thinks that 2 weeks of this growth need more than 140 units, and answers that the product is likely to sell out in the second week. The case is made up.

## Read thinking between tool calls

Set `display` to `"summarized"` and read the thinking blocks in each response of the loop. This request returns a tool result, and the response can start with thinking about it.

<CodeGroup>
  ```bash cURL wrap
  # The token comes from ant auth login. A workload or key holder sends its own credential.
  curl https://api.anthropic.com/v1/messages \
    -H "Authorization: Bearer $(ant auth print-credentials --access-token)" \
    -H "anthropic-version: 2026-10-21" \
    -H "content-type: application/json" \
    -d '{
      "model": "claude-opus-5-6",
      "max_tokens": 16000,
      "thinking": {"type": "adaptive", "display": "summarized"},
      "tools": [{
        "name": "get_record",
        "description": "Get a product or supplier record by ID.",
        "input_schema": {
          "type": "object",
          "properties": {"id": {"type": "string"}},
          "required": ["id"]
        }
      }],
      "messages": [
        {"role": "user", "content": "Will product MUG-7 sell out before a reorder lands?"},
        {"role": "assistant", "content": [{
          "type": "tool_use",
          "id": "toolu_01D7FLrfh4GYq7yT1ULFeyMV",
          "name": "get_record",
          "input": {"id": "MUG-7"}
        }]},
        {"role": "user", "content": [{
          "type": "tool_result",
          "tool_use_id": "toolu_01D7FLrfh4GYq7yT1ULFeyMV",
          "content": "stock: 140, sales by week: 20, 35, 61, suppliers: SUP-2, SUP-5"
        }]}
      ]
    }'
  ```

  ```bash CLI wrap
  ant messages create <<'YAML'
  model: claude-opus-5-6
  max_tokens: 16000
  thinking:
    type: adaptive
    display: summarized
  tools:
    - name: get_record
      description: Get a product or supplier record by ID.
      input_schema:
        type: object
        properties:
          id: {type: string}
        required: [id]
  messages:
    - role: user
      content: Will product MUG-7 sell out before a reorder lands?
    - role: assistant
      content:
        - type: tool_use
          id: toolu_01D7FLrfh4GYq7yT1ULFeyMV
          name: get_record
          input: {id: MUG-7}
    - role: user
      content:
        - type: tool_result
          tool_use_id: toolu_01D7FLrfh4GYq7yT1ULFeyMV
          content: "stock: 140, sales by week: 20, 35, 61, suppliers: SUP-2, SUP-5"
  YAML
  ```

  ```python Python
  client = anthropic.Anthropic()

  tool_use_id = "toolu_01D7FLrfh4GYq7yT1ULFeyMV"

  response = client.messages.create(
      model="claude-opus-5-6",
      max_tokens=16000,
      thinking={"type": "adaptive", "display": "summarized"},
      tools=[
          {
              "name": "get_record",
              "description": "Get a product or supplier record by ID.",
              "input_schema": {
                  "type": "object",
                  "properties": {"id": {"type": "string"}},
                  "required": ["id"],
              },
          }
      ],
      messages=[
          {
              "role": "user",
              "content": "Will product MUG-7 sell out before a reorder lands?",
          },
          # Claude's first response. Send it back whole, with any thinking
          # blocks.
          {
              "role": "assistant",
              "content": [
                  {
                      "type": "tool_use",
                      "id": tool_use_id,
                      "name": "get_record",
                      "input": {"id": "MUG-7"},
                  }
              ],
          },
          {
              "role": "user",
              "content": [
                  {
                      "type": "tool_result",
                      "tool_use_id": tool_use_id,
                      "content": "stock: 140, sales by week: 20, 35, 61, "
                      "suppliers: SUP-2, SUP-5",
                  }
              ],
          },
      ],
  )

  for block in response.content:
      match block.type:
          case "thinking" if block.thinking:
              print(f"Thinking: {block.thinking}")
          case "tool_use":
              print(f"Tool call: {block.name}")
          case "text":
              print(block.text)
  ```

  ```typescript TypeScript
  const client = new Anthropic();

  const toolUseId = "toolu_01D7FLrfh4GYq7yT1ULFeyMV";

  const response = await client.messages.create({
    model: "claude-opus-5-6",
    max_tokens: 16000,
    thinking: { type: "adaptive", display: "summarized" },
    tools: [
      {
        name: "get_record",
        description: "Get a product or supplier record by ID.",
        input_schema: {
          type: "object",
          properties: { id: { type: "string" } },
          required: ["id"]
        }
      }
    ],
    messages: [
      {
        role: "user",
        content: "Will product MUG-7 sell out before a reorder lands?"
      },
      // Claude's first response. Send it back whole, with any thinking blocks.
      {
        role: "assistant",
        content: [
          {
            type: "tool_use",
            id: toolUseId,
            name: "get_record",
            input: { id: "MUG-7" }
          }
        ]
      },
      {
        role: "user",
        content: [
          {
            type: "tool_result",
            tool_use_id: toolUseId,
            content: "stock: 140, sales by week: 20, 35, 61, suppliers: SUP-2, SUP-5"
          }
        ]
      }
    ]
  });

  for (const block of response.content) {
    switch (block.type) {
      case "thinking":
        if (block.thinking) {
          console.log(`Thinking: ${block.thinking}`);
        }
        break;
      case "tool_use":
        console.log(`Tool call: ${block.name}`);
        break;
      case "text":
        console.log(block.text);
        break;
    }
  }
  ```

  ```csharp C#
  AnthropicClient client = new();

  var toolUseId = "toolu_01D7FLrfh4GYq7yT1ULFeyMV";

  var response = await client.Messages.Create(new MessageCreateParams
  {
      Model = Model.ClaudeOpus5_6,
      MaxTokens = 16000,
      Thinking = new ThinkingConfigAdaptive { Display = Display.Summarized },
      Tools =
      [
          new Tool
          {
              Name = "get_record",
              Description = "Get a product or supplier record by ID.",
              InputSchema = new InputSchema
              {
                  Properties = new Dictionary<string, JsonElement>
                  {
                      ["id"] = JsonSerializer.SerializeToElement(
                          new { type = "string" }
                      ),
                  },
                  Required = ["id"],
              },
          },
      ],
      Messages =
      [
          new UserMessageParam
          {
              Content = "Will product MUG-7 sell out before a reorder lands?",
          },
          // Claude's first response. Send it back whole, with any thinking
          // blocks.
          new AssistantMessageParam
          {
              Content = new List<ContentBlockParam>
              {
                  new ToolUseBlockParam
                  {
                      ID = toolUseId,
                      Name = "get_record",
                      Input = new Dictionary<string, JsonElement>
                      {
                          ["id"] = JsonSerializer.SerializeToElement("MUG-7"),
                      },
                  },
              },
          },
          new UserMessageParam
          {
              Content = new List<ContentBlockParam>
              {
                  new ToolResultBlockParam(toolUseId)
                  {
                      Content = "stock: 140, sales by week: 20, 35, 61, "
                          + "suppliers: SUP-2, SUP-5",
                  },
              },
          },
      ],
  });

  foreach (var block in response.Content)
  {
      if (block.TryPickThinking(out var thinking) && thinking.Thinking != "")
      {
          Console.WriteLine($"Thinking: {thinking.Thinking}");
      }
      else if (block.TryPickToolUse(out var toolUse))
      {
          Console.WriteLine($"Tool call: {toolUse.Name}");
      }
      else if (block.TryPickText(out var text))
      {
          Console.WriteLine(text.Text);
      }
  }
  ```

  ```go Go
  client := anthropic.NewClient()

  question := "Will product MUG-7 sell out before a reorder lands?"
  toolUseID := "toolu_01D7FLrfh4GYq7yT1ULFeyMV"
  toolInput := map[string]any{"id": "MUG-7"}
  toolResult := "stock: 140, sales by week: 20, 35, 61, " +
  	"suppliers: SUP-2, SUP-5"

  ctx := context.Background()
  response, err := client.Messages.New(ctx, anthropic.MessageNewParams{
  	Model:     anthropic.ModelClaudeOpus5_6,
  	MaxTokens: 16000,
  	Thinking: anthropic.ThinkingConfigParamUnion{
  		OfAdaptive: &anthropic.ThinkingConfigAdaptiveParam{
  			Display: anthropic.ThinkingConfigAdaptiveDisplaySummarized,
  		},
  	},
  	Tools: []anthropic.ToolUnionParam{{
  		OfTool: &anthropic.ToolParam{
  			Name: "get_record",
  			Description: anthropic.String(
  				"Get a product or supplier record by ID.",
  			),
  			InputSchema: anthropic.ToolInputSchemaParam{
  				Properties: map[string]any{
  					"id": map[string]any{"type": "string"},
  				},
  				Required: []string{"id"},
  			},
  		},
  	}},
  	Messages: []anthropic.MessageParam{
  		anthropic.NewUserMessage(anthropic.NewTextBlock(question)),
  		// Claude's first response. Send it back whole, with any thinking
  		// blocks.
  		anthropic.NewAssistantMessage(
  			anthropic.NewToolUseBlock(toolUseID, toolInput, "get_record"),
  		),
  		anthropic.NewUserMessage(
  			anthropic.NewToolResultBlock(toolUseID, toolResult, false),
  		),
  	},
  })
  if err != nil {
  	log.Fatal(err)
  }

  for _, block := range response.Content {
  	switch block := block.AsAny().(type) {
  	case anthropic.ThinkingBlock:
  		if block.Thinking != "" {
  			fmt.Println("Thinking:", block.Thinking)
  		}
  	case anthropic.ToolUseBlock:
  		fmt.Println("Tool call:", block.Name)
  	case anthropic.TextBlock:
  		fmt.Println(block.Text)
  	}
  }
  ```

  ```java Java
  AnthropicClient client = AnthropicOkHttpClient.fromEnv();

  String toolUseId = "toolu_01D7FLrfh4GYq7yT1ULFeyMV";

  MessageCreateParams params = MessageCreateParams.builder()
      .model(Model.CLAUDE_OPUS_5_6)
      .maxTokens(16000L)
      .thinking(ThinkingConfigAdaptive.builder()
          .display(ThinkingConfigAdaptive.Display.SUMMARIZED)
          .build())
      .addTool(Tool.builder()
          .name("get_record")
          .description("Get a product or supplier record by ID.")
          .inputSchema(Tool.InputSchema.builder()
              .properties(
                  JsonValue.from(Map.of("id", Map.of("type", "string"))))
              .required(List.of("id"))
              .build())
          .build())
      .addUserMessage("Will product MUG-7 sell out before a reorder lands?")
      // Claude's first response. Send it back whole, with any thinking
      // blocks.
      .addAssistantMessageOfContentBlockParams(List.of(
          ContentBlockParam.ofToolUse(ToolUseBlockParam.builder()
              .id(toolUseId)
              .name("get_record")
              .input(ToolUseBlockParam.Input.builder()
                  .putAdditionalProperty("id", JsonValue.from("MUG-7"))
                  .build())
              .build())))
      .addUserMessageOfContentBlockParams(List.of(
          ContentBlockParam.ofToolResult(ToolResultBlockParam.builder()
              .toolUseId(toolUseId)
              .content("stock: 140, sales by week: 20, 35, 61, "
                  + "suppliers: SUP-2, SUP-5")
              .build())))
      .build();

  Message response = client.messages().create(params);

  for (var block : response.content()) {
      block.thinking()
          .filter(thinking -> !thinking.thinking().isEmpty())
          .ifPresent(thinking ->
              IO.println("Thinking: " + thinking.thinking()));
      block.toolUse().ifPresent(toolUse ->
          IO.println("Tool call: " + toolUse.name()));
      block.text().ifPresent(text -> IO.println(text.text()));
  }
  ```

  ```php PHP
  $client = new Client();

  $toolUseId = 'toolu_01D7FLrfh4GYq7yT1ULFeyMV';

  $response = $client->messages->create(
      model: Model::CLAUDE_OPUS_5_6,
      maxTokens: 16000,
      thinking: ['type' => 'adaptive', 'display' => 'summarized'],
      tools: [[
          'name' => 'get_record',
          'description' => 'Get a product or supplier record by ID.',
          'inputSchema' => [
              'type' => 'object',
              'properties' => ['id' => ['type' => 'string']],
              'required' => ['id'],
          ],
      ]],
      messages: [
          [
              'role' => 'user',
              'content' => 'Will product MUG-7 sell out before a reorder lands?',
          ],
          // Claude's first response. Send it back whole, with any thinking
          // blocks.
          ['role' => 'assistant', 'content' => [[
              'type' => 'tool_use',
              'id' => $toolUseId,
              'name' => 'get_record',
              'input' => ['id' => 'MUG-7'],
          ]]],
          ['role' => 'user', 'content' => [[
              'type' => 'tool_result',
              'toolUseID' => $toolUseId,
              'content' => 'stock: 140, sales by week: 20, 35, 61, '
                  . 'suppliers: SUP-2, SUP-5',
          ]]],
      ],
  );

  foreach ($response->content as $block) {
      switch (true) {
          case $block instanceof \Anthropic\Messages\ThinkingBlock:
              if ($block->thinking !== '') {
                  echo "Thinking: {$block->thinking}\n";
              }
              break;
          case $block instanceof \Anthropic\Messages\ToolUseBlock:
              echo "Tool call: {$block->name}\n";
              break;
          case $block instanceof \Anthropic\Messages\TextBlock:
              echo $block->text, PHP_EOL;
              break;
      }
  }
  ```

  ```ruby Ruby
  client = Anthropic::Client.new

  tool_use_id = "toolu_01D7FLrfh4GYq7yT1ULFeyMV"

  response = client.messages.create(
    model: Anthropic::Model::CLAUDE_OPUS_5_6,
    max_tokens: 16_000,
    thinking: {type: :adaptive, display: :summarized},
    tools: [
      {
        name: "get_record",
        description: "Get a product or supplier record by ID.",
        input_schema: {
          type: "object",
          properties: {id: {type: "string"}},
          required: ["id"]
        }
      }
    ],
    messages: [
      {
        role: "user",
        content: "Will product MUG-7 sell out before a reorder lands?"
      },
      # Claude's first response. Send it back whole, with any thinking blocks.
      {
        role: "assistant",
        content: [
          {
            type: "tool_use",
            id: tool_use_id,
            name: "get_record",
            input: {id: "MUG-7"}
          }
        ]
      },
      {
        role: "user",
        content: [
          {
            type: "tool_result",
            tool_use_id: tool_use_id,
            content: "stock: 140, sales by week: 20, 35, 61, " \
                     "suppliers: SUP-2, SUP-5"
          }
        ]
      }
    ]
  )

  response.content.each do |block|
    case block
    when Anthropic::Models::ThinkingBlock
      puts "Thinking: #{block.thinking}" unless block.thinking.empty?
    when Anthropic::Models::ToolUseBlock
      puts "Tool call: #{block.name}"
    when Anthropic::Models::TextBlock
      puts block.text
    end
  end
  ```

  ```rust Rust
  // cargo add anthropic schemars serde_json --features anthropic/schemars
  // ...
  #[derive(JsonSchema)]
  struct GetRecord {
      id: String,
  }

  #[tokio::main]
  async fn main() -> anthropic::Result<()> {
      let client = Client::from_env()?;

      let tool_use_id = "toolu_01D7FLrfh4GYq7yT1ULFeyMV";

      let tool = Tool::for_type::<GetRecord>("get_record")
          .description("Get a product or supplier record by ID.");

      let tool_use = ToolUseBlockParam::builder()
          .id(tool_use_id)
          .name("get_record")
          .input(json!({"id": "MUG-7"}))
          .build();
      let tool_result = ToolResultBlockParam::new(tool_use_id)
          .content("stock: 140, sales by week: 20, 35, 61, suppliers: SUP-2, SUP-5");

      let thinking = ThinkingConfigAdaptive::new().display(ThinkingDisplayMode::Summarized);
      let params = MessageCreateParams::builder()
          .model(Model::ClaudeOpus5_6)
          .max_tokens(16_000)
          .thinking(thinking)
          .add_tool(tool)
          .messages([
              MessageParam::user("Will product MUG-7 sell out before a reorder lands?"),
              // Claude's first response. Send it back whole, with any thinking
              // blocks.
              MessageParam::assistant(vec![tool_use]),
              MessageParam::user(vec![tool_result]),
          ])
          .build();
      let response = client.messages().create(params).await?;

      for block in &response.content {
          match block {
              ContentBlock::Thinking(block) if !block.thinking.is_empty() => {
                  println!("Thinking: {}", block.thinking)
              }
              ContentBlock::ToolUse(block) => {
                  println!("Tool call: {}", block.name)
              }
              ContentBlock::Text(block) => println!("{}", block.text),
              _ => {}
          }
      }
      Ok(())
  }
  ```
</CodeGroup>

Send each response back whole, with its thinking blocks, when you return the next result. [Thinking with tool use](https://platform.claude.com/docs/en/build-with-claude/thinking/reference/tool-use) has the rules.

## Ask for more reflection on results

When Claude moves on too fast, raise [effort](https://platform.claude.com/docs/en/build-with-claude/effort) or add a line to the system prompt. Claude often skips thinking when the next call is obvious.

```text System wrap
After each tool result, reflect on what it shows and plan your next step before you act.
```

## Considerations

* **Cost:** Each round of thinking is billed as output and then as input for the rest of the turn. [Thinking pricing](https://platform.claude.com/docs/en/build-with-claude/thinking/pricing) shows how to measure it.
* **Output limit:** `max_tokens` applies to each request, so it doesn’t bound the whole loop. A [task budget](https://platform.claude.com/docs/en/build-with-claude/task-budgets) gives Claude a target for the turn.
* **Caching:** More thinking blocks sit between tool results, so dropping or clearing one invalidates more of the cache. [Thinking context and caching](https://platform.claude.com/docs/en/build-with-claude/thinking/reference/context-and-caching) lists what each change invalidates.
* **Extended thinking:** With [extended thinking](https://platform.claude.com/docs/en/build-with-claude/extended-thinking), which is deprecated, interleaved thinking needs a beta. [Interleaving by model](https://platform.claude.com/docs/en/build-with-claude/extended-thinking/reference#interleaving-by-model), in Extended thinking reference, lists where it works.

## Examples

<CardGroup cols={2}>
  <Card title="Build an agent that thinks across tool calls" icon="graduation-cap" href="https://platform.claude.com/docs/en/build-with-claude/thinking/examples/think-with-tools-across-turns">
    Build a small inventory agent that reasons between tool calls and keeps its reasoning from one turn to the next.
  </Card>
</CardGroup>

## Availability

Interleaved thinking is available or in beta on select models and eligible for zero data retention and HIPAA readiness.

### API support

* **[Messages API](https://platform.claude.com/docs/en/build-with-claude/working-with-messages)**: On by default. Part of adaptive thinking.
* **[Managed Agents](https://platform.claude.com/docs/en/managed-agents/overview)**: Always on. Part of adaptive thinking, which Managed Agents sets.

#### Claude API

| API | Status | Models |
| ----- | ----- | ----- |
| [Messages API](https://platform.claude.com/docs/en/build-with-claude/working-with-messages) | Available | [Claude Fable 5.2](https://platform.claude.com/docs/en/models/fable-5-2/overview), [Claude Mythos 5.2](https://platform.claude.com/docs/en/models/mythos-5-2/overview), [Claude Fable 5.1](https://platform.claude.com/docs/en/models/fable-5-1/overview), [Claude Mythos 5.1](https://platform.claude.com/docs/en/models/mythos-5-1/overview), [Claude Fable 5](https://platform.claude.com/docs/en/models/fable-5/overview), [Claude Mythos 5](https://platform.claude.com/docs/en/models/mythos-5/overview), Claude Mythos Preview, [Claude Opus 5.6](https://platform.claude.com/docs/en/models/opus-5-6/overview), [Claude Opus 5.5](https://platform.claude.com/docs/en/models/opus-5-5/overview), [Claude Opus 5](https://platform.claude.com/docs/en/models/opus-5/overview), [Claude Opus 4.8](https://platform.claude.com/docs/en/models/opus-4-8/overview), [Claude Opus 4.7](https://platform.claude.com/docs/en/models/opus-4-7/overview), [Claude Opus 4.6](https://platform.claude.com/docs/en/models/opus-4-6/overview), [Claude Sonnet 5.6](https://platform.claude.com/docs/en/models/sonnet-5-6/overview), [Claude Sonnet 5.5](https://platform.claude.com/docs/en/models/sonnet-5-5/overview), [Claude Sonnet 5](https://platform.claude.com/docs/en/models/sonnet-5/overview), [Claude Sonnet 4.6](https://platform.claude.com/docs/en/models/sonnet-4-6/overview), [Claude Haiku 5.5](https://platform.claude.com/docs/en/models/haiku-5-5/overview) |
| [Messages API](https://platform.claude.com/docs/en/build-with-claude/working-with-messages) | Beta<sup>1</sup> | [Claude Opus 4.5](https://platform.claude.com/docs/en/models/opus-4-5/overview), [Claude Haiku 4.5](https://platform.claude.com/docs/en/models/haiku-4-5/overview) |
| [Managed Agents](https://platform.claude.com/docs/en/managed-agents/overview) | Available | Claude Fable 5.2, Claude Mythos 5.2, Claude Fable 5.1, Claude Mythos 5.1, Claude Fable 5, Claude Mythos 5, Claude Mythos Preview, Claude Opus 5.6, Claude Opus 5.5, Claude Opus 5, Claude Opus 4.8, Claude Opus 4.7, Claude Opus 4.6, Claude Sonnet 5.6, Claude Sonnet 5.5, Claude Sonnet 5, Claude Sonnet 4.6, Claude Haiku 5.5 |

1. Claude Opus 4.5 and Claude Haiku 4.5 interleave only with the deprecated extended thinking and the beta. See [Interleaving by model](https://platform.claude.com/docs/en/build-with-claude/extended-thinking/reference#interleaving-by-model).

#### [Amazon Bedrock](https://platform.claude.com/docs/en/build-with-claude/claude-in-amazon-bedrock)

| API | Status | Models |
| ----- | ----- | ----- |
| [Messages API](https://platform.claude.com/docs/en/build-with-claude/working-with-messages) | Available | Claude Fable 5.1, Claude Mythos 5.1, Claude Fable 5, Claude Mythos 5, Claude Opus 5.5, Claude Opus 5, Claude Opus 4.8, Claude Opus 4.7, Claude Sonnet 5.5, Claude Sonnet 5, Claude Haiku 5.5 |
| [Messages API](https://platform.claude.com/docs/en/build-with-claude/working-with-messages) | Beta<sup>1</sup> | Claude Haiku 4.5 |

1. Claude Opus 4.5 and Claude Haiku 4.5 interleave only with the deprecated extended thinking and the beta. See [Interleaving by model](https://platform.claude.com/docs/en/build-with-claude/extended-thinking/reference#interleaving-by-model).

#### [Amazon Bedrock (bedrock-runtime)](https://platform.claude.com/docs/en/build-with-claude/claude-on-amazon-bedrock-legacy)

| API | Status | Models |
| ----- | ----- | ----- |
| [Messages API](https://platform.claude.com/docs/en/build-with-claude/working-with-messages) | Available | Claude Fable 5.2, Claude Mythos 5.2, Claude Fable 5.1, Claude Mythos 5.1, Claude Fable 5, Claude Opus 5.6, Claude Opus 5.5, Claude Opus 5, Claude Opus 4.8, Claude Opus 4.7, Claude Opus 4.6, Claude Sonnet 5.6, Claude Sonnet 5.5, Claude Sonnet 5, Claude Sonnet 4.6, Claude Haiku 5.5 |
| [Messages API](https://platform.claude.com/docs/en/build-with-claude/working-with-messages) | Beta<sup>1</sup> | Claude Opus 4.5, Claude Haiku 4.5 |

1. Claude Opus 4.5 and Claude Haiku 4.5 interleave only with the deprecated extended thinking and the beta. See [Interleaving by model](https://platform.claude.com/docs/en/build-with-claude/extended-thinking/reference#interleaving-by-model).

#### [Claude Platform on AWS](https://platform.claude.com/docs/en/build-with-claude/claude-platform-on-aws)

| API | Status | Models |
| ----- | ----- | ----- |
| [Messages API](https://platform.claude.com/docs/en/build-with-claude/working-with-messages) | Available | Claude Fable 5.2, Claude Fable 5.1, Claude Fable 5, Claude Opus 5.6, Claude Opus 5.5, Claude Opus 5, Claude Opus 4.8, Claude Opus 4.7, Claude Opus 4.6, Claude Sonnet 5.6, Claude Sonnet 5.5, Claude Sonnet 5, Claude Sonnet 4.6, Claude Haiku 5.5 |
| [Messages API](https://platform.claude.com/docs/en/build-with-claude/working-with-messages) | Beta<sup>1</sup> | Claude Opus 4.5, Claude Haiku 4.5 |
| [Managed Agents](https://platform.claude.com/docs/en/managed-agents/overview) | Available | Claude Fable 5.2, Claude Fable 5.1, Claude Fable 5, Claude Opus 5.6, Claude Opus 5.5, Claude Opus 5, Claude Opus 4.8, Claude Opus 4.7, Claude Opus 4.6, Claude Sonnet 5.6, Claude Sonnet 5.5, Claude Sonnet 5, Claude Sonnet 4.6, Claude Haiku 5.5 |

1. Claude Opus 4.5 and Claude Haiku 4.5 interleave only with the deprecated extended thinking and the beta. See [Interleaving by model](https://platform.claude.com/docs/en/build-with-claude/extended-thinking/reference#interleaving-by-model).

#### [Claude Models on Google Cloud (Anthropic managed)](https://platform.claude.com/docs/en/build-with-claude/claude-models-on-google-cloud/anthropic-managed)

| API | Status | Models |
| ----- | ----- | ----- |
| [Messages API](https://platform.claude.com/docs/en/build-with-claude/working-with-messages) | Available | Claude Fable 5.2, Claude Mythos 5.2, Claude Fable 5.1, Claude Mythos 5.1, Claude Fable 5, Claude Mythos 5, Claude Opus 5.6, Claude Opus 5.5, Claude Opus 5, Claude Opus 4.8, Claude Opus 4.7, Claude Opus 4.6, Claude Sonnet 5.6, Claude Sonnet 5.5, Claude Sonnet 5, Claude Sonnet 4.6, Claude Haiku 5.5 |
| [Messages API](https://platform.claude.com/docs/en/build-with-claude/working-with-messages) | Beta<sup>1</sup> | Claude Opus 4.5, Claude Haiku 4.5 |
| [Managed Agents](https://platform.claude.com/docs/en/managed-agents/overview) | Available | Claude Fable 5.2, Claude Mythos 5.2, Claude Fable 5.1, Claude Mythos 5.1, Claude Fable 5, Claude Mythos 5, Claude Opus 5.6, Claude Opus 5.5, Claude Opus 5, Claude Opus 4.8, Claude Opus 4.7, Claude Opus 4.6, Claude Sonnet 5.6, Claude Sonnet 5.5, Claude Sonnet 5, Claude Sonnet 4.6, Claude Haiku 5.5 |

1. Claude Opus 4.5 and Claude Haiku 4.5 interleave only with the deprecated extended thinking and the beta. See [Interleaving by model](https://platform.claude.com/docs/en/build-with-claude/extended-thinking/reference#interleaving-by-model).

#### [Claude Models on Google Cloud (Google managed)](https://platform.claude.com/docs/en/build-with-claude/claude-models-on-google-cloud/google-managed), [Microsoft Foundry (hosted on Anthropic)](https://platform.claude.com/docs/en/build-with-claude/claude-in-microsoft-foundry)

| API | Status | Models |
| ----- | ----- | ----- |
| [Messages API](https://platform.claude.com/docs/en/build-with-claude/working-with-messages) | Available | Claude Fable 5.2, Claude Mythos 5.2, Claude Fable 5.1, Claude Mythos 5.1, Claude Fable 5, Claude Mythos 5, Claude Opus 5.6, Claude Opus 5.5, Claude Opus 5, Claude Opus 4.8, Claude Opus 4.7, Claude Opus 4.6, Claude Sonnet 5.6, Claude Sonnet 5.5, Claude Sonnet 5, Claude Sonnet 4.6, Claude Haiku 5.5 |
| [Messages API](https://platform.claude.com/docs/en/build-with-claude/working-with-messages) | Beta<sup>1</sup> | Claude Opus 4.5, Claude Haiku 4.5 |

1. Claude Opus 4.5 and Claude Haiku 4.5 interleave only with the deprecated extended thinking and the beta. See [Interleaving by model](https://platform.claude.com/docs/en/build-with-claude/extended-thinking/reference#interleaving-by-model).

#### [Microsoft Foundry (hosted on Azure)](https://platform.claude.com/docs/en/build-with-claude/claude-in-microsoft-foundry)

| API | Status | Models |
| ----- | ----- | ----- |
| [Messages API](https://platform.claude.com/docs/en/build-with-claude/working-with-messages) | Available | Claude Opus 5.5, Claude Opus 5, Claude Opus 4.8, Claude Sonnet 5.6, Claude Sonnet 5.5, Claude Sonnet 5, Claude Haiku 5.5 |
| [Messages API](https://platform.claude.com/docs/en/build-with-claude/working-with-messages) | Beta<sup>1</sup> | Claude Haiku 4.5 |

1. Claude Opus 4.5 and Claude Haiku 4.5 interleave only with the deprecated extended thinking and the beta. See [Interleaving by model](https://platform.claude.com/docs/en/build-with-claude/extended-thinking/reference#interleaving-by-model).

### Required beta headers

[Beta headers overview](https://platform.claude.com/docs/en/api/beta-headers)

Beta headers allow you to access experimental features and new model capabilities before they become part of the standard API.

| Header | APIs | Models |
| ----- | ----- | ----- |
| `interleaved-thinking-2025-05-14` | [Messages API](https://platform.claude.com/docs/en/build-with-claude/working-with-messages) | Claude Haiku 4.5, Claude Opus 4.5 |

### Data handling

[Data handling overview](https://platform.claude.com/docs/en/manage-claude/api-and-data-retention#feature-eligibility)

| Item | Zero data retention | HIPAA |
| ----- | ----- | ----- |
| Status | Eligible (restrictions apply to [Covered Models](https://platform.claude.com/docs/en/manage-claude/api-and-data-retention#model-specific-data-retention-requirements)) | Eligible |

Applicable endpoints:

* `/v1/messages`