---
title: Progress updates
url: https://platform.claude.com/docs/en/build-with-claude/thinking/progress-updates
description: Show the short notes that Claude writes between tool calls, and keep its reasoning hidden.
featureMetadata:
  status: beta
  betaHeader: thinking-display-updates-2026-08-18
  zdr:
    eligibility: eligible
    note: Restrictions apply to [Covered Models](https://platform.claude.com/docs/en/manage-claude/api-and-data-retention#model-specific-data-retention-requirements).
  supportedModels:
    - claude-fable-5-2
    - claude-mythos-5-2
    - claude-fable-5-1
    - claude-mythos-5-1
    - claude-fable-5
    - claude-opus-5-6
    - claude-opus-5-5
    - claude-sonnet-5-6
    - claude-sonnet-5-5
  supportedPlatforms:
    Claude API: beta
    Amazon Bedrock: beta
    Amazon Bedrock (bedrock-runtime):
      availability: beta
      note: Send the beta in the `anthropic_beta` array of the request body.
    Claude Platform on AWS: beta
    Claude Models on Google Cloud (Anthropic managed): beta
    Claude Models on Google Cloud (Google managed): beta
    Microsoft Foundry: beta
---

> **The display setting for progress updates is in beta:** Send the `thinking-display-updates-2026-08-18` beta with each request.

**API support**: Usage differs by product.

* **Messages API**: Set `thinking.display` to `"updates"`.
* **Managed Agents**: Not available. An agent has no `thinking` field, so it has no display setting.

Let Claude help you with this page

Add to my project:

```text
/claude-api show progress updates in this project's agent, as https://platform.claude.com/docs/en/build-with-claude/thinking/progress-updates describes
```

Explain it:

```text
Read https://platform.claude.com/docs/en/build-with-claude/thinking/progress-updates and explain how progress updates would help my app
```

Progress updates are short notes that Claude writes between tool calls, on what it found and what it does next. They’re written for the person who’s watching the agent, and aren’t reasoning. Show them as a status line so that a long task doesn’t look stalled.

## When to use progress updates

Use progress updates when you:

* Have an agent interface that goes quiet during long runs of tool calls
* Want a status line for each step, with no reasoning on screen
* Switched models, and the notes between tool calls stopped showing as text

[Show a summary of the thinking](https://platform.claude.com/docs/en/build-with-claude/thinking#show-a-summary-of-the-thinking) when you want to show the reasoning too. Use [thinking titles](https://platform.claude.com/docs/en/build-with-claude/thinking/titles) when you want a status line while Claude thinks. Give Claude a [custom tool](https://platform.claude.com/docs/en/agents-and-tools/tool-use/define-tools) that sends a message when people need exact text partway through, such as code.

The display setting for progress updates is available only on the Messages API. With Managed Agents, follow an agent’s progress with [session events](https://platform.claude.com/docs/en/managed-agents/events-and-streaming).

## What progress updates do

A progress update comes back as its own thinking block, right before the tool call that it introduces. By default, that block is empty, so an app that shows only text blocks looks silent. One value of `thinking.display` fills in the updates and leaves the reasoning blocks empty.

![Conversation: between two tool calls, Claude writes a progress update that the app shows as a status line](https://platform.claude.com/docs/images/progress-updates-conversation.svg)

A conversation with two tool calls. The user asks why logins fail after an hour. Claude calls read\_file on auth.py, your app runs it, and the result says that tokens last 3,600 seconds. Claude then writes a progress update, which the app shows as a status line: tokens in auth.py last an hour, and Claude is checking whether session.py refreshes them. Claude calls read\_file on session.py, and the result shows no refresh call. Claude answers that the retry path never refreshes the expired token.

Available on models including Claude Fable 5.2 and Claude Opus 5.6. See [Availability](https://platform.claude.com/docs/en/build-with-claude/thinking/progress-updates#feature-availability) for all supported models.

## Show progress updates

Set `display` to `"updates"`, send the beta, and show every thinking block that has text. This request returns a tool result, and its system prompt asks for a note before each call.

<CodeGroup>
  ```bash cURL wrap
  # The token comes from ant auth login. A workload or key holder sends its own credential.
  curl https://api.anthropic.com/v1/messages \
    -H "Authorization: Bearer $(ant auth print-credentials --access-token)" \
    -H "anthropic-version: 2026-10-21" \
    -H "anthropic-beta: thinking-display-updates-2026-08-18" \
    -H "content-type: application/json" \
    -d '{
      "model": "claude-opus-5-5",
      "max_tokens": 16000,
      "thinking": {"type": "adaptive", "display": "updates"},
      "system": "Before each tool call, say what you found and what comes next.",
      "tools": [{
        "name": "read_file",
        "description": "Read a file in the repository.",
        "input_schema": {
          "type": "object",
          "properties": {"path": {"type": "string"}},
          "required": ["path"]
        }
      }],
      "messages": [
        {"role": "user", "content": "Logins fail after an hour. Find out why."},
        {"role": "assistant", "content": [{
          "type": "tool_use",
          "id": "toolu_01D7FLrfh4GYq7yT1ULFeyMV",
          "name": "read_file",
          "input": {"path": "auth.py"}
        }]},
        {"role": "user", "content": [{
          "type": "tool_result",
          "tool_use_id": "toolu_01D7FLrfh4GYq7yT1ULFeyMV",
          "content": "from session import retry  # tokens last 3600s"
        }]}
      ]
    }'
  ```

  ```bash CLI
  ant beta:messages create \
    --beta thinking-display-updates-2026-08-18 <<'YAML'
  model: claude-opus-5-5
  max_tokens: 16000
  thinking:
    type: adaptive
    display: updates
  system: Before each tool call, say what you found and what comes next.
  tools:
    - name: read_file
      description: Read a file in the repository.
      input_schema:
        type: object
        properties:
          path: {type: string}
        required: [path]
  messages:
    - role: user
      content: Logins fail after an hour. Find out why.
    - role: assistant
      content:
        - type: tool_use
          id: toolu_01D7FLrfh4GYq7yT1ULFeyMV
          name: read_file
          input: {path: auth.py}
    - role: user
      content:
        - type: tool_result
          tool_use_id: toolu_01D7FLrfh4GYq7yT1ULFeyMV
          content: "from session import retry  # tokens last 3600s"
  YAML
  ```

  ```python Python
  client = anthropic.Anthropic()

  tool_use_id = "toolu_01D7FLrfh4GYq7yT1ULFeyMV"

  response = client.beta.messages.create(
      model="claude-opus-5-5",
      max_tokens=16000,
      thinking={"type": "adaptive", "display": "updates"},
      betas=["thinking-display-updates-2026-08-18"],
      system="Before each tool call, say what you found and what comes next.",
      tools=[
          {
              "name": "read_file",
              "description": "Read a file in the repository.",
              "input_schema": {
                  "type": "object",
                  "properties": {"path": {"type": "string"}},
                  "required": ["path"],
              },
          }
      ],
      messages=[
          {
              "role": "user",
              "content": "Logins fail after an hour. Find out why.",
          },
          # Claude's first response. Send it back whole, with
          # any thinking blocks.
          {
              "role": "assistant",
              "content": [
                  {
                      "type": "tool_use",
                      "id": tool_use_id,
                      "name": "read_file",
                      "input": {"path": "auth.py"},
                  }
              ],
          },
          {
              "role": "user",
              "content": [
                  {
                      "type": "tool_result",
                      "tool_use_id": tool_use_id,
                      "content": ("from session import retry  # tokens last 3600s"),
                  }
              ],
          },
      ],
  )

  for block in response.content:
      match block.type:
          case "thinking" if block.thinking:
              print(f"Update: {block.thinking}")
          case "tool_use":
              print(f"Tool call: {block.name}")
          case "text":
              print(block.text)
  ```

  ```typescript TypeScript
  const client = new Anthropic();

  const toolUseId = "toolu_01D7FLrfh4GYq7yT1ULFeyMV";

  const response = await client.beta.messages.create({
    model: "claude-opus-5-5",
    max_tokens: 16000,
    thinking: { type: "adaptive", display: "updates" },
    betas: ["thinking-display-updates-2026-08-18"],
    system: "Before each tool call, say what you found and what comes next.",
    tools: [
      {
        name: "read_file",
        description: "Read a file in the repository.",
        input_schema: {
          type: "object",
          properties: { path: { type: "string" } },
          required: ["path"]
        }
      }
    ],
    messages: [
      { role: "user", content: "Logins fail after an hour. Find out why." },
      // Claude's first response. Send it back whole, with any thinking blocks.
      {
        role: "assistant",
        content: [
          {
            type: "tool_use",
            id: toolUseId,
            name: "read_file",
            input: { path: "auth.py" }
          }
        ]
      },
      {
        role: "user",
        content: [
          {
            type: "tool_result",
            tool_use_id: toolUseId,
            content: "from session import retry  # tokens last 3600s"
          }
        ]
      }
    ]
  });

  for (const block of response.content) {
    switch (block.type) {
      case "thinking":
        if (block.thinking) {
          console.log(`Update: ${block.thinking}`);
        }
        break;
      case "tool_use":
        console.log(`Tool call: ${block.name}`);
        break;
      case "text":
        console.log(block.text);
        break;
    }
  }
  ```

  ```csharp C#
  AnthropicClient client = new();

  var toolUseId = "toolu_01D7FLrfh4GYq7yT1ULFeyMV";

  var response = await client.Beta.Messages.Create(new MessageCreateParams
  {
      Model = Model.ClaudeOpus5_5,
      MaxTokens = 16000,
      Thinking = new BetaThinkingConfigAdaptive { Display = Display.Updates },
      Betas = [AnthropicBeta.ThinkingDisplayUpdates2026_08_18],
      System = "Before each tool call, say what you found and what comes next.",
      Tools =
      [
          new BetaTool
          {
              Name = "read_file",
              Description = "Read a file in the repository.",
              InputSchema = new InputSchema
              {
                  Properties = new Dictionary<string, JsonElement>
                  {
                      ["path"] = JsonSerializer.SerializeToElement(
                          new { type = "string" }),
                  },
                  Required = ["path"],
              },
          },
      ],
      Messages =
      [
          new BetaUserMessageParam
          {
              Content = "Logins fail after an hour. Find out why.",
          },
          // Claude's first response. Send it back whole, with
          // any thinking blocks.
          new BetaAssistantMessageParam
          {
              Content = new List<BetaContentBlockParam>
              {
                  new BetaToolUseBlockParam
                  {
                      ID = toolUseId,
                      Name = "read_file",
                      Input = new Dictionary<string, JsonElement>
                      {
                          ["path"] =
                              JsonSerializer.SerializeToElement("auth.py"),
                      },
                  },
              },
          },
          new BetaUserMessageParam
          {
              Content = new List<BetaContentBlockParam>
              {
                  new BetaToolResultBlockParam(toolUseId)
                  {
                      Content = "from session import retry  # tokens last 3600s",
                  },
              },
          },
      ],
  });

  foreach (var block in response.Content)
  {
      if (block.TryPickThinking(out var thinking) && thinking.Thinking != "")
      {
          Console.WriteLine($"Update: {thinking.Thinking}");
      }
      else if (block.TryPickToolUse(out var toolUse))
      {
          Console.WriteLine($"Tool call: {toolUse.Name}");
      }
      else if (block.TryPickText(out var text))
      {
          Console.WriteLine(text.Text);
      }
  }
  ```

  ```go Go
  client := anthropic.NewClient()

  question := "Logins fail after an hour. Find out why."
  toolUseID := "toolu_01D7FLrfh4GYq7yT1ULFeyMV"
  toolInput := map[string]any{"path": "auth.py"}
  toolResult := "from session import retry  # tokens last 3600s"

  params := anthropic.BetaMessageNewParams{
  	Model:     anthropic.ModelClaudeOpus5_5,
  	MaxTokens: 16000,
  	Thinking: anthropic.BetaThinkingConfigParamUnion{
  		OfAdaptive: &anthropic.BetaThinkingConfigAdaptiveParam{
  			Display: anthropic.BetaThinkingConfigAdaptiveDisplayUpdates,
  		},
  	},
  	Betas: []anthropic.AnthropicBeta{
  		anthropic.AnthropicBetaThinkingDisplayUpdates2026_08_18,
  	},
  	System: []anthropic.BetaTextBlockParam{{
  		Text: "Before each tool call, say what you found " +
  			"and what comes next.",
  	}},
  	Tools: []anthropic.BetaToolUnionParam{{
  		OfTool: &anthropic.BetaToolParam{
  			Name: "read_file",
  			Description: anthropic.String(
  				"Read a file in the repository.",
  			),
  			InputSchema: anthropic.BetaToolInputSchemaParam{
  				Properties: map[string]any{
  					"path": map[string]any{"type": "string"},
  				},
  				Required: []string{"path"},
  			},
  		},
  	}},
  	Messages: []anthropic.BetaMessageParam{
  		anthropic.NewBetaUserMessage(anthropic.NewBetaTextBlock(question)),
  		// Claude's first response. Send it back whole, with
  		// any thinking blocks.
  		{OfAssistant: &anthropic.BetaAssistantMessageParam{
  			Content: []anthropic.BetaContentBlockParamUnion{
  				anthropic.NewBetaToolUseBlock(
  					toolUseID, toolInput, "read_file",
  				),
  			},
  		}},
  		anthropic.NewBetaUserMessage(
  			anthropic.NewBetaToolResultBlock(toolUseID, toolResult, false),
  		),
  	},
  }
  response, err := client.Beta.Messages.New(context.Background(), params)
  if err != nil {
  	log.Fatal(err)
  }

  for _, block := range response.Content {
  	switch block := block.AsAny().(type) {
  	case anthropic.BetaThinkingBlock:
  		if block.Thinking != "" {
  			fmt.Println("Update:", block.Thinking)
  		}
  	case anthropic.BetaToolUseBlock:
  		fmt.Println("Tool call:", block.Name)
  	case anthropic.BetaTextBlock:
  		fmt.Println(block.Text)
  	}
  }
  ```

  ```java Java
  AnthropicClient client = AnthropicOkHttpClient.fromEnv();

  String toolUseId = "toolu_01D7FLrfh4GYq7yT1ULFeyMV";

  MessageCreateParams params = MessageCreateParams.builder()
      .model(Model.CLAUDE_OPUS_5_5)
      .maxTokens(16000L)
      .thinking(BetaThinkingConfigAdaptive.builder()
          .display(BetaThinkingConfigAdaptive.Display.UPDATES)
          .build())
      .addBeta(AnthropicBeta.THINKING_DISPLAY_UPDATES_2026_08_18)
      .system(
          "Before each tool call, say what you found and what comes next.")
      .addTool(BetaTool.builder()
          .name("read_file")
          .description("Read a file in the repository.")
          .inputSchema(BetaTool.InputSchema.builder()
              .properties(
                  JsonValue.from(Map.of("path", Map.of("type", "string"))))
              .required(List.of("path"))
              .build())
          .build())
      .addUserMessage("Logins fail after an hour. Find out why.")
      // Claude's first response. Send it back whole, with
      // any thinking blocks.
      .addAssistantMessageOfContentBlockParams(List.of(
          BetaContentBlockParam.ofToolUse(BetaToolUseBlockParam.builder()
              .id(toolUseId)
              .name("read_file")
              .input(BetaToolUseBlockParam.Input.builder()
                  .putAdditionalProperty("path", JsonValue.from("auth.py"))
                  .build())
              .build())))
      .addUserMessageOfContentBlockParams(List.of(
          BetaContentBlockParam.ofToolResult(
              BetaToolResultBlockParam.builder()
                  .toolUseId(toolUseId)
                  .content("from session import retry  # tokens last 3600s")
                  .build())))
      .build();

  BetaMessage response = client.beta().messages().create(params);

  for (var block : response.content()) {
      block.thinking()
          .filter(thinking -> !thinking.thinking().isEmpty())
          .ifPresent(
              thinking -> IO.println("Update: " + thinking.thinking()));
      block.toolUse().ifPresent(
          toolUse -> IO.println("Tool call: " + toolUse.name()));
      block.text().ifPresent(text -> IO.println(text.text()));
  }
  ```

  ```php PHP
  $client = new Client();

  $toolUseId = 'toolu_01D7FLrfh4GYq7yT1ULFeyMV';

  $response = $client->beta->messages->create(
      model: Model::CLAUDE_OPUS_5_5,
      maxTokens: 16000,
      thinking: ['type' => 'adaptive', 'display' => 'updates'],
      betas: [AnthropicBeta::THINKING_DISPLAY_UPDATES_2026_08_18],
      system: 'Before each tool call, say what you found and what comes next.',
      tools: [[
          'name' => 'read_file',
          'description' => 'Read a file in the repository.',
          'inputSchema' => [
              'type' => 'object',
              'properties' => ['path' => ['type' => 'string']],
              'required' => ['path'],
          ],
      ]],
      messages: [
          [
              'role' => 'user',
              'content' => 'Logins fail after an hour. Find out why.',
          ],
          // Claude's first response. Send it back whole, with
          // any thinking blocks.
          ['role' => 'assistant', 'content' => [[
              'type' => 'tool_use',
              'id' => $toolUseId,
              'name' => 'read_file',
              'input' => ['path' => 'auth.py'],
          ]]],
          ['role' => 'user', 'content' => [[
              'type' => 'tool_result',
              'toolUseID' => $toolUseId,
              'content' => 'from session import retry  # tokens last 3600s',
          ]]],
      ],
  );

  foreach ($response->content as $block) {
      switch (true) {
          case $block instanceof \Anthropic\Beta\Messages\BetaThinkingBlock:
              if ($block->thinking !== '') {
                  echo "Update: {$block->thinking}\n";
              }
              break;
          case $block instanceof \Anthropic\Beta\Messages\BetaToolUseBlock:
              echo "Tool call: {$block->name}\n";
              break;
          case $block instanceof \Anthropic\Beta\Messages\BetaTextBlock:
              echo $block->text, PHP_EOL;
              break;
      }
  }
  ```

  ```ruby Ruby
  client = Anthropic::Client.new

  tool_use_id = "toolu_01D7FLrfh4GYq7yT1ULFeyMV"

  response = client.beta.messages.create(
    model: Anthropic::Model::CLAUDE_OPUS_5_5,
    max_tokens: 16_000,
    thinking: {type: :adaptive, display: :updates},
    betas: [Anthropic::AnthropicBeta::THINKING_DISPLAY_UPDATES_2026_08_18],
    system_: "Before each tool call, say what you found and what comes next.",
    tools: [
      {
        name: "read_file",
        description: "Read a file in the repository.",
        input_schema: {
          type: "object",
          properties: {path: {type: "string"}},
          required: ["path"]
        }
      }
    ],
    messages: [
      {role: "user", content: "Logins fail after an hour. Find out why."},
      # Claude's first response. Send it back whole, with any thinking blocks.
      {
        role: "assistant",
        content: [
          {
            type: "tool_use",
            id: tool_use_id,
            name: "read_file",
            input: {path: "auth.py"}
          }
        ]
      },
      {
        role: "user",
        content: [
          {
            type: "tool_result",
            tool_use_id: tool_use_id,
            content: "from session import retry  # tokens last 3600s"
          }
        ]
      }
    ]
  )

  response.content.each do |block|
    case block
    when Anthropic::Models::Beta::BetaThinkingBlock
      puts "Update: #{block.thinking}" unless block.thinking.empty?
    when Anthropic::Models::Beta::BetaToolUseBlock
      puts "Tool call: #{block.name}"
    when Anthropic::Models::Beta::BetaTextBlock
      puts block.text
    end
  end
  ```

  ```rust Rust
  // cargo add anthropic schemars serde_json --features anthropic/schemars
  // ...
  #[derive(JsonSchema)]
  struct ReadFile {
      path: String,
  }

  #[tokio::main]
  async fn main() -> anthropic::Result<()> {
      let client = Client::from_env()?;

      let tool_use_id = "toolu_01D7FLrfh4GYq7yT1ULFeyMV";

      let tool =
          BetaTool::for_type::<ReadFile>("read_file").description("Read a file in the repository.");

      let tool_use = BetaToolUseBlockParam::builder()
          .id(tool_use_id)
          .name("read_file")
          .input(json!({"path": "auth.py"}))
          .build();
      let tool_result = BetaToolResultBlockParam::new(tool_use_id)
          .content("from session import retry  # tokens last 3600s");

      let thinking = BetaThinkingConfigAdaptive::new().display(BetaThinkingDisplayMode::Updates);
      let params = MessageCreateParams::builder()
          .model(Model::ClaudeOpus5_5)
          .max_tokens(16_000)
          .thinking(thinking)
          .add_beta(AnthropicBeta::ThinkingDisplayUpdates2026_08_18)
          .system("Before each tool call, say what you found and what comes next.")
          .add_tool(tool)
          .messages([
              BetaMessageParam::user("Logins fail after an hour. Find out why."),
              // Claude's first response. Send it back whole, with
              // any thinking blocks.
              BetaMessageParam::assistant(vec![tool_use]),
              BetaMessageParam::user(vec![tool_result]),
          ])
          .build();
      let response = client.beta().messages().create(params).await?;

      for block in &response.content {
          match block {
              BetaContentBlock::Thinking(block) if !block.thinking.is_empty() => {
                  println!("Update: {}", block.thinking)
              }
              BetaContentBlock::ToolUse(block) => {
                  println!("Tool call: {}", block.name)
              }
              BetaContentBlock::Text(block) => println!("{}", block.text),
              _ => {}
          }
      }
      Ok(())
  }
  ```
</CodeGroup>

Claude can skip a progress update or write a short remark as a text block, so handle both cases.

## Send the updates back

Add the whole response to `messages`, as with any thinking block. The text of a progress update is a summary, and the block gives Claude its full note on the next request.

## Ask for more updates

Say in the system prompt when you want progress updates, such as before the first tool call and at the end. Claude writes fewer at higher [effort](https://platform.claude.com/docs/en/build-with-claude/effort) and in long chains of calls. If a turn still goes quiet, follow [Reminding a quiet agent to send progress updates](https://platform.claude.com/docs/en/build-with-claude/thinking/examples/reminding-a-quiet-agent-to-send-progress-updates).

## Considerations

* **Cost:** Progress updates are billed as output tokens at their full length, whether or not you show them. [Thinking pricing](https://platform.claude.com/docs/en/build-with-claude/thinking/pricing) has the usage fields.
* **Timing:** In a stream, a pause of several seconds before a progress update is normal.
* **Interrupted responses:** A response that’s cut off can end with a progress update that says so. [Progress updates reference](https://platform.claude.com/docs/en/build-with-claude/thinking/progress-updates/reference) shows how to continue.
* **Related feature:** [Interleaved thinking](https://platform.claude.com/docs/en/build-with-claude/thinking/interleaved) is reasoning between tool calls. A response can have interleaved thinking, progress updates, or both.

## Reference

<CardGroup cols={2}>
  <Card title="Progress updates reference" icon="file" href="https://platform.claude.com/docs/en/build-with-claude/thinking/progress-updates/reference">
    Which models write progress updates, where the blocks sit, how they stream, and how to handle responses that stop early.
  </Card>
</CardGroup>

## Examples

<CardGroup cols={2}>
  <Card title="Reminding a quiet agent to send progress updates" icon="message" href="https://platform.claude.com/docs/en/build-with-claude/thinking/examples/reminding-a-quiet-agent-to-send-progress-updates">
    Count silent tool-calling steps, and send a turn-scoped system message that asks Claude for an update.
  </Card>
</CardGroup>

## Availability

Progress updates are in beta on select models and eligible for zero data retention.

### API support

* **[Messages API](https://platform.claude.com/docs/en/build-with-claude/working-with-messages)**: Set `thinking.display` to `"updates"`.
* **[Managed Agents](https://platform.claude.com/docs/en/managed-agents/overview)**: Not available. An agent has no `thinking` field, so it has no display setting.

#### Claude API, [Claude Models on Google Cloud (Anthropic managed)](https://platform.claude.com/docs/en/build-with-claude/claude-models-on-google-cloud/anthropic-managed), [Claude Models on Google Cloud (Google managed)](https://platform.claude.com/docs/en/build-with-claude/claude-models-on-google-cloud/google-managed), [Microsoft Foundry (hosted on Anthropic)](https://platform.claude.com/docs/en/build-with-claude/claude-in-microsoft-foundry)

| API | Status | Models |
| ----- | ----- | ----- |
| [Messages API](https://platform.claude.com/docs/en/build-with-claude/working-with-messages) | Beta | [Claude Fable 5.2](https://platform.claude.com/docs/en/models/fable-5-2/overview), [Claude Mythos 5.2](https://platform.claude.com/docs/en/models/mythos-5-2/overview), [Claude Fable 5.1](https://platform.claude.com/docs/en/models/fable-5-1/overview), [Claude Mythos 5.1](https://platform.claude.com/docs/en/models/mythos-5-1/overview), [Claude Fable 5](https://platform.claude.com/docs/en/models/fable-5/overview), [Claude Opus 5.6](https://platform.claude.com/docs/en/models/opus-5-6/overview), [Claude Opus 5.5](https://platform.claude.com/docs/en/models/opus-5-5/overview), [Claude Sonnet 5.6](https://platform.claude.com/docs/en/models/sonnet-5-6/overview), [Claude Sonnet 5.5](https://platform.claude.com/docs/en/models/sonnet-5-5/overview) |

#### [Amazon Bedrock](https://platform.claude.com/docs/en/build-with-claude/claude-in-amazon-bedrock)

| API | Status | Models |
| ----- | ----- | ----- |
| [Messages API](https://platform.claude.com/docs/en/build-with-claude/working-with-messages) | Beta | Claude Fable 5.1, Claude Mythos 5.1, Claude Fable 5, Claude Opus 5.5, Claude Sonnet 5.5 |

#### [Amazon Bedrock (bedrock-runtime)](https://platform.claude.com/docs/en/build-with-claude/claude-on-amazon-bedrock-legacy)

| API | Status | Models |
| ----- | ----- | ----- |
| [Messages API](https://platform.claude.com/docs/en/build-with-claude/working-with-messages) | Beta<sup>1</sup> | Claude Fable 5.2, Claude Mythos 5.2, Claude Fable 5.1, Claude Mythos 5.1, Claude Fable 5, Claude Opus 5.6, Claude Opus 5.5, Claude Sonnet 5.6, Claude Sonnet 5.5 |

1. Send the beta in the `anthropic_beta` array of the request body.

#### [Claude Platform on AWS](https://platform.claude.com/docs/en/build-with-claude/claude-platform-on-aws)

| API | Status | Models |
| ----- | ----- | ----- |
| [Messages API](https://platform.claude.com/docs/en/build-with-claude/working-with-messages) | Beta | Claude Fable 5.2, Claude Fable 5.1, Claude Fable 5, Claude Opus 5.6, Claude Opus 5.5, Claude Sonnet 5.6, Claude Sonnet 5.5 |

#### [Microsoft Foundry (hosted on Azure)](https://platform.claude.com/docs/en/build-with-claude/claude-in-microsoft-foundry)

| API | Status | Models |
| ----- | ----- | ----- |
| [Messages API](https://platform.claude.com/docs/en/build-with-claude/working-with-messages) | Beta | Claude Opus 5.5, Claude Sonnet 5.6, Claude Sonnet 5.5 |

### Required beta headers

[Beta headers overview](https://platform.claude.com/docs/en/api/beta-headers)

Beta headers allow you to access experimental features and new model capabilities before they become part of the standard API.

* `thinking-display-updates-2026-08-18`

### Data handling

[Data handling overview](https://platform.claude.com/docs/en/manage-claude/api-and-data-retention#feature-eligibility)

| Item | Zero data retention |
| ----- | ----- |
| Status | Eligible (restrictions apply to [Covered Models](https://platform.claude.com/docs/en/manage-claude/api-and-data-retention#model-specific-data-retention-requirements)) |

Applicable endpoints:

* `/v1/messages` with `thinking`