---
title: Thinking FAQ
url: https://platform.claude.com/docs/en/build-with-claude/thinking/faq
description: Short answers about what thinking shows, what it costs, and what to store and send back.
featureMetadata:
  status: stable
  zdr:
    eligibility: eligible
    note: Restrictions apply to [Covered Models](https://platform.claude.com/docs/en/manage-claude/api-and-data-retention#model-specific-data-retention-requirements).
  supportedModels:
    - claude-fable-5-2
    - claude-mythos-5-2
    - claude-fable-5-1
    - claude-mythos-5-1
    - claude-fable-5
    - claude-mythos-5
    - claude-mythos-preview
    - claude-opus-5-6
    - claude-opus-5-5
    - claude-opus-5
    - claude-sonnet-5-6
    - claude-sonnet-5-5
    - claude-sonnet-5
    - claude-haiku-5-5
    - claude-haiku-4-5-20251001
    - claude-opus-4-8
    - claude-opus-4-7
    - claude-opus-4-6
    - claude-sonnet-4-6
    - claude-opus-4-5-20251101
  supportedPlatforms:
    Claude API: stable
    Amazon Bedrock: stable
    Amazon Bedrock (bedrock-runtime): stable
    Claude Platform on AWS: stable
    Claude Models on Google Cloud (Anthropic managed): stable
    Claude Models on Google Cloud (Google managed): stable
    Microsoft Foundry: stable
---

## Is the text in a thinking block what Claude actually thought?

No, it’s a summary. A different model writes it from Claude’s full thinking, and it keeps the key ideas. No `display` value returns the raw thinking. In the rare case that you need it, [contact Anthropic sales](mailto:sales@anthropic.com).

## Does hiding thinking make a response cheaper or faster?

Faster in a stream, but not cheaper. You pay for the full thinking with any `display` value. With `"omitted"`, the API sends no thinking text ahead of a streamed answer, so the answer can start sooner.

## Does Claude think on every request?

No. With [adaptive thinking](https://platform.claude.com/docs/en/build-with-claude/thinking/adaptive), Claude determines for each request whether to think. One conversation can have turns with thinking and turns without it. Claude Fable 5.2 thinks before almost every reply at `high` effort and higher.

## Does thinking make every answer better?

No. Thinking helps most when the answer depends on steps, as in math, coding, analysis, and agent work. A lookup or a short label gains little, and Claude thinks little about those. Thinking adds no facts that Claude lacks.

## Do I still need to ask Claude to think step by step?

No. Start without that instruction, because thinking already does the work. If answers are shallow, raise [effort](https://platform.claude.com/docs/en/build-with-claude/effort) first. Then, [steer thinking from the prompt](https://platform.claude.com/docs/en/build-with-claude/thinking/adaptive#steer-thinking-from-the-prompt).

## Do I have to store thinking blocks and send them back?

Yes, during a tool loop. In other turns, it’s recommended, because the models that keep earlier blocks use that reasoning. [Send thinking blocks back](https://platform.claude.com/docs/en/build-with-claude/thinking/reference/blocks#send-thinking-blocks-back), in Thinking blocks, has the rules.

## Can I send thinking blocks to another model or platform?

Yes, send them unchanged. The API drops a block that the model can’t read and doesn’t bill it. [Switch models and back](https://platform.claude.com/docs/en/build-with-claude/preserved-thinking#switching-models) says which switches keep the reasoning.

## How is thinking different from effort?

Thinking is the work that Claude does before it answers. [Effort](https://platform.claude.com/docs/en/build-with-claude/effort) sets how many tokens Claude spends on the whole response, which includes how often and how deeply it thinks. `adaptive` is a thinking type, not an effort level.

## More on thinking

<CardGroup cols={2}>
  <Card title="Thinking" icon="brain" href="https://platform.claude.com/docs/en/build-with-claude/thinking">
    Let Claude reason through a problem before it answers, and choose how much of that reasoning you see.
  </Card>

  <Card title="Pricing" icon="coins" href="https://platform.claude.com/docs/en/build-with-claude/thinking/pricing">
    How thinking tokens are billed, where the response reports them, and how to limit what thinking costs.
  </Card>

  <Card title="Troubleshooting" icon="tool" href="https://platform.claude.com/docs/en/build-with-claude/thinking-troubleshooting">
    Fix empty or missing thinking blocks, cut-off answers, lost cache hits, and errors about thinking blocks.
  </Card>
</CardGroup>

## Reference

<CardGroup cols={2}>
  <Card title="Thinking configuration" icon="file" href="https://platform.claude.com/docs/en/build-with-claude/thinking/reference/configuration">
    The `thinking` field, what each model does with each value, display defaults, and the limits that apply with thinking.
  </Card>

  <Card title="Thinking blocks" icon="file" href="https://platform.claude.com/docs/en/build-with-claude/thinking/reference/blocks">
    The thinking and redacted thinking blocks in a response, their summaries and signatures, how they stream, and how to send them back.
  </Card>

  <Card title="Thinking with tool use" icon="file" href="https://platform.claude.com/docs/en/build-with-claude/thinking/reference/tool-use">
    How thinking works in a tool loop, with the blocks to send back, changes during a turn, tool choice, and where thinking appears.
  </Card>

  <Card title="Thinking context and caching" icon="file" href="https://platform.claude.com/docs/en/build-with-claude/thinking/reference/context-and-caching">
    Which earlier thinking blocks each model keeps, how thinking counts against the context window, and what invalidates the prompt cache.
  </Card>
</CardGroup>

## Examples

<CardGroup cols={2}>
  <Card title="Streaming thinking summaries" icon="lightbulb" href="https://platform.claude.com/docs/en/build-with-claude/thinking/examples/streaming-thinking-summaries">
    Show a summary of Claude’s thinking as it arrives, and then the answer.
  </Card>

  <Card title="Build an agent that thinks across tool calls" icon="graduation-cap" href="https://platform.claude.com/docs/en/build-with-claude/thinking/examples/think-with-tools-across-turns">
    Build a small inventory agent that reasons between tool calls and keeps its reasoning from one turn to the next.
  </Card>
</CardGroup>