---
title: Thinking pricing
url: https://platform.claude.com/docs/en/build-with-claude/thinking/pricing
description: How thinking tokens are billed, where the response reports them, and how to limit what thinking costs.
featureMetadata:
  status: stable
  zdr:
    eligibility: eligible
    note: Restrictions apply to [Covered Models](https://platform.claude.com/docs/en/manage-claude/api-and-data-retention#model-specific-data-retention-requirements).
  supportedModels:
    - claude-fable-5-2
    - claude-mythos-5-2
    - claude-fable-5-1
    - claude-mythos-5-1
    - claude-fable-5
    - claude-mythos-5
    - claude-mythos-preview
    - claude-opus-5-6
    - claude-opus-5-5
    - claude-opus-5
    - claude-sonnet-5-6
    - claude-sonnet-5-5
    - claude-sonnet-5
    - claude-haiku-5-5
    - claude-haiku-4-5-20251001
    - claude-opus-4-8
    - claude-opus-4-7
    - claude-opus-4-6
    - claude-sonnet-4-6
    - claude-opus-4-5-20251101
  supportedPlatforms:
    Claude API: stable
    Amazon Bedrock: stable
    Amazon Bedrock (bedrock-runtime): stable
    Claude Platform on AWS: stable
    Claude Models on Google Cloud (Anthropic managed): stable
    Claude Models on Google Cloud (Google managed): stable
    Microsoft Foundry: stable
---

## Rates

Thinking has no separate price. The tokens that Claude uses to think are billed as output tokens, whether or not the response shows them. Thinking blocks from earlier turns that stay in the context are billed as input tokens. Writing the summary of the thinking has no charge.

For each model’s token prices, see [Pricing](https://platform.claude.com/docs/en/about-claude/pricing#model-pricing).

## How usage is counted

`usage.output_tokens` is the number that’s billed for the response. It includes the full thinking, so it doesn’t match the text that you can see. `usage.output_tokens_details.thinking_tokens` is the part of that total that went to thinking.

```json Response
{
  "usage": {
    "input_tokens": 64,
    "output_tokens": 505,
    "output_tokens_details": {
      "thinking_tokens": 163
    }
  }
}
```

* **Display:** The bill is the same for every `display` value. Hiding the text doesn’t lower it.
* **Earlier turns:** A thinking block that stays in the context counts as input at the length of the full thinking, not of its summary. [Blocks kept by model](https://platform.claude.com/docs/en/build-with-claude/thinking/reference/context-and-caching#blocks-kept-by-model), in Thinking context and caching, lists which models keep them.
* **Dropped blocks:** A block that the API strips or drops isn’t billed.
* **System prompt:** While thinking is active, the API adds a system prompt that supports it.
* **Streaming:** `output_tokens_details` arrives only in the final `message_delta` event.
* **Other model calls:** Both counts leave out compaction summaries, advisor calls, and attempts before a fallback. Those are entries in `usage.iterations`, which have no thinking count of their own. See [Count compaction usage](https://platform.claude.com/docs/en/build-with-claude/compaction-on-demand#understanding-usage), [Advisor tool usage and billing](https://platform.claude.com/docs/en/agents-and-tools/tool-use/advisor-tool#usage-and-billing), and [Server-side fallback pricing](https://platform.claude.com/docs/en/build-with-claude/refusals-and-fallback/server-side-fallback/pricing).
* **Progress updates:** [Progress updates](https://platform.claude.com/docs/en/build-with-claude/thinking/progress-updates) count toward `output_tokens` at their full length and aren’t part of `thinking_tokens`.

## Worked example

Suppose Claude Opus 5.5 gets a 2,000-token prompt, thinks for 3,000 tokens, and writes a 500-token answer. Its rates in USD are $4 per million input tokens and $20 per million output tokens.

| Part | Tokens | Billed as | Cost in USD |
| ----- | ----- | ----- | ----- |
| Prompt | 2,000 | Input | $0.008 |
| Thinking | 3,000 | Output | $0.06 |
| Answer | 500 | Output | $0.01 |

Thinking is the largest part of this bill. On the next turn, those 3,000 tokens come back as input, with the prompt and the answer.

## Controlling spend

* **Lower effort:** Claude thinks less often and for less time at a lower [effort](https://platform.claude.com/docs/en/build-with-claude/effort) level. Hard tasks can lose quality, so compare levels on your own prompts.
* **Cache the conversation:** [Prompt caching](https://platform.claude.com/docs/en/build-with-claude/prompt-caching) bills earlier turns, thinking included, at the cache read rate. Keep the thinking settings the same so that the cache keeps matching.
* **Clear earlier thinking:** [Thinking block clearing](https://platform.claude.com/docs/en/build-with-claude/context-editing#thinking-block-clearing) removes blocks from earlier turns. Claude loses that reasoning, and the cache misses from the first cleared block.
* **Cap each request:** `max_tokens` is a hard limit on thinking and text together. A limit that’s too low cuts off the answer, and each request of a tool loop has its own.
* **Pace a whole task:** A [task budget](https://platform.claude.com/docs/en/build-with-claude/task-budgets) tells Claude how many tokens an agent loop has. It’s a target and not a cap.

## More on thinking

<CardGroup cols={2}>
  <Card title="Thinking" icon="brain" href="https://platform.claude.com/docs/en/build-with-claude/thinking">
    Let Claude reason through a problem before it answers, and choose how much of that reasoning you see.
  </Card>

  <Card title="Troubleshooting" icon="tool" href="https://platform.claude.com/docs/en/build-with-claude/thinking-troubleshooting">
    Fix empty or missing thinking blocks, cut-off answers, lost cache hits, and errors about thinking blocks.
  </Card>

  <Card title="FAQ" icon="help" href="https://platform.claude.com/docs/en/build-with-claude/thinking/faq">
    Short answers about what thinking shows, what it costs, and what to store and send back.
  </Card>
</CardGroup>

## Reference

<CardGroup cols={2}>
  <Card title="Thinking configuration" icon="file" href="https://platform.claude.com/docs/en/build-with-claude/thinking/reference/configuration">
    The `thinking` field, what each model does with each value, display defaults, and the limits that apply with thinking.
  </Card>

  <Card title="Thinking blocks" icon="file" href="https://platform.claude.com/docs/en/build-with-claude/thinking/reference/blocks">
    The thinking and redacted thinking blocks in a response, their summaries and signatures, how they stream, and how to send them back.
  </Card>

  <Card title="Thinking with tool use" icon="file" href="https://platform.claude.com/docs/en/build-with-claude/thinking/reference/tool-use">
    How thinking works in a tool loop, with the blocks to send back, changes during a turn, tool choice, and where thinking appears.
  </Card>

  <Card title="Thinking context and caching" icon="file" href="https://platform.claude.com/docs/en/build-with-claude/thinking/reference/context-and-caching">
    Which earlier thinking blocks each model keeps, how thinking counts against the context window, and what invalidates the prompt cache.
  </Card>
</CardGroup>

## Examples

<CardGroup cols={2}>
  <Card title="Streaming thinking summaries" icon="lightbulb" href="https://platform.claude.com/docs/en/build-with-claude/thinking/examples/streaming-thinking-summaries">
    Show a summary of Claude’s thinking as it arrives, and then the answer.
  </Card>

  <Card title="Build an agent that thinks across tool calls" icon="graduation-cap" href="https://platform.claude.com/docs/en/build-with-claude/thinking/examples/think-with-tools-across-turns">
    Build a small inventory agent that reasons between tool calls and keeps its reasoning from one turn to the next.
  </Card>
</CardGroup>