---
title: Thinking titles
url: https://platform.claude.com/docs/en/build-with-claude/thinking/titles
description: Stream short status lines that say what Claude is working on while it thinks.
featureMetadata:
  status: beta
  betaHeader: thinking-display-titles-2026-12-01
  zdr:
    eligibility: eligible
    note: Restrictions apply to [Covered Models](https://platform.claude.com/docs/en/manage-claude/api-and-data-retention#model-specific-data-retention-requirements).
  supportedModels:
    - claude-fable-5-2
    - claude-mythos-5-2
    - claude-fable-5-1
    - claude-mythos-5-1
    - claude-fable-5
    - claude-mythos-5
    - claude-mythos-preview
    - claude-opus-5-6
    - claude-opus-5-5
    - claude-opus-5
    - claude-sonnet-5-6
    - claude-sonnet-5-5
    - claude-sonnet-5
    - claude-haiku-5-5
    - claude-haiku-4-5-20251001
    - claude-opus-4-8
    - claude-opus-4-7
    - claude-opus-4-6
    - claude-sonnet-4-6
    - claude-opus-4-5-20251101
  supportedPlatforms:
    Claude API: beta
    Amazon Bedrock: beta
    Amazon Bedrock (bedrock-runtime):
      availability: beta
      note: Claude 4.6 and earlier models might reject the beta header with a 400 error.
    Claude Platform on AWS: beta
    Claude Models on Google Cloud (Anthropic managed): beta
    Claude Models on Google Cloud (Google managed): beta
    Microsoft Foundry: beta
---

> **Thinking titles are in beta:** Send the `thinking-display-titles-2026-12-01` beta with each request.

**API support**: Usage differs by product.

* **Messages API**: Stream the request, and set `thinking.display` to `"titles"`.
* **Managed Agents**: Not available. An agent has no `thinking` field, so it has no display setting.

A thinking title is a short status line that says what Claude is working on. Titles stream while Claude thinks, so your interface can show progress during long reasoning.

## When to use thinking titles

Use thinking titles when you:

* Stream responses, and users wait with no text while Claude thinks
* Want a status line during the reasoning, not the reasoning itself

[Show a summary of the thinking](https://platform.claude.com/docs/en/build-with-claude/thinking#show-a-summary-of-the-thinking) when you want to show the reasoning. Use [progress updates](https://platform.claude.com/docs/en/build-with-claude/thinking/progress-updates) when you want only the notes between tool calls.

Thinking titles are available only on the Messages API. With Managed Agents, follow an agent’s progress with [session events](https://platform.claude.com/docs/en/managed-agents/events-and-streaming).

## What thinking titles do

Titles take the place of the summary in each thinking block, so a request gets titles or summaries, not both. They work on Claude 4 and later models, with [adaptive thinking](https://platform.claude.com/docs/en/build-with-claude/thinking/adaptive) or [extended thinking](https://platform.claude.com/docs/en/build-with-claude/extended-thinking). If a request can’t get titles, such as when it doesn’t stream, the API treats `"titles"` as `"omitted"`.

## Show thinking titles

Stream the request, set `display` to `"titles"`, and send the beta.

<CodeGroup>
  ```bash cURL
  # The token comes from ant auth login. A workload or key holder sends its own credential.
  curl https://api.anthropic.com/v1/messages \
    -H "Authorization: Bearer $(ant auth print-credentials --access-token)" \
    -H "anthropic-version: 2026-10-21" \
    -H "anthropic-beta: thinking-display-titles-2026-12-01" \
    -H "content-type: application/json" \
    -d '{
      "model": "claude-opus-5-6",
      "max_tokens": 16000,
      "stream": true,
      "thinking": {
        "type": "adaptive",
        "display": "titles"
      },
      "messages": [
        {
          "role": "user",
          "content": "In five steps, plan a no-downtime move of a 2 TB orders table."
        }
      ]
    }'
  ```

  ```bash CLI
  ant beta:messages create \
    --beta thinking-display-titles-2026-12-01 \
    --model claude-opus-5-6 \
    --max-tokens 16000 \
    --thinking '{type: adaptive, display: titles}' \
    --message '{role: user, content: "In five steps, plan a no-downtime move of a 2 TB orders table."}' \
    --stream
  ```

  ```python Python
  client = anthropic.Anthropic()

  with client.beta.messages.stream(
      model="claude-opus-5-6",
      max_tokens=16000,
      betas=["thinking-display-titles-2026-12-01"],
      thinking={"type": "adaptive", "display": "titles"},
      messages=[
          {
              "role": "user",
              "content": "In five steps, plan a no-downtime move of a 2 TB orders table.",
          }
      ],
  ) as stream:
      for event in stream:
          match event.type:
              case "thinking":
                  print(event.thinking, end="", flush=True)
              case "text":
                  print(event.text, end="", flush=True)
  ```

  ```typescript TypeScript
  const client = new Anthropic();

  const stream = client.beta.messages.stream({
    model: "claude-opus-5-6",
    max_tokens: 16000,
    betas: ["thinking-display-titles-2026-12-01"],
    thinking: { type: "adaptive", display: "titles" },
    messages: [
      { role: "user", content: "In five steps, plan a no-downtime move of a 2 TB orders table." }
    ]
  });

  stream.on("thinking", (title) => process.stdout.write(title));
  stream.on("text", (text) => process.stdout.write(text));
  await stream.done();
  ```

  ```csharp C#
  using Anthropic.Models.Beta.Messages;
  using Model = Anthropic.Models.Messages.Model;

  AnthropicClient client = new();

  var parameters = new MessageCreateParams
  {
      Model = Model.ClaudeOpus5_6,
      MaxTokens = 16000,
      Betas = ["thinking-display-titles-2026-12-01"],
      Thinking = new BetaThinkingConfigAdaptive { Display = Display.Titles },
      Messages = [new BetaUserMessageParam { Content = "In five steps, plan a no-downtime move of a 2 TB orders table." }]
  };

  await foreach (var rawEvent in client.Beta.Messages.CreateStreaming(parameters))
  {
      if (rawEvent.TryPickContentBlockDelta(out var delta))
      {
          if (delta.Delta.TryPickThinking(out var thinkingDelta))
          {
              Console.Write(thinkingDelta.Thinking);
          }
          else if (delta.Delta.TryPickText(out var textDelta))
          {
              Console.Write(textDelta.Text);
          }
      }
  }
  ```

  ```go Go
  client := anthropic.NewClient()

  stream := client.Beta.Messages.NewStreaming(context.TODO(), anthropic.BetaMessageNewParams{
  	Model:     anthropic.ModelClaudeOpus5_6,
  	MaxTokens: 16000,
  	Betas:     []anthropic.AnthropicBeta{"thinking-display-titles-2026-12-01"},
  	Thinking: anthropic.BetaThinkingConfigParamUnion{
  		OfAdaptive: &anthropic.BetaThinkingConfigAdaptiveParam{
  			Display: anthropic.BetaThinkingConfigAdaptiveDisplayTitles,
  		},
  	},
  	Messages: []anthropic.BetaMessageParam{
  		anthropic.NewBetaUserMessage(anthropic.NewBetaTextBlock("In five steps, plan a no-downtime move of a 2 TB orders table.")),
  	},
  })

  for stream.Next() {
  	if event, ok := stream.Current().AsAny().(anthropic.BetaRawContentBlockDeltaEvent); ok {
  		switch delta := event.Delta.AsAny().(type) {
  		case anthropic.BetaThinkingDelta:
  			fmt.Print(delta.Thinking)
  		case anthropic.BetaTextDelta:
  			fmt.Print(delta.Text)
  		}
  	}
  }
  if err := stream.Err(); err != nil {
  	log.Fatal(err)
  }
  ```

  ```java Java
  import com.anthropic.models.beta.messages.BetaThinkingConfigAdaptive;
  import com.anthropic.models.beta.messages.MessageCreateParams;

  void main() {
      AnthropicClient client = AnthropicOkHttpClient.fromEnv();

      MessageCreateParams params = MessageCreateParams.builder()
          .model(Model.CLAUDE_OPUS_5_6)
          .maxTokens(16000L)
          .addBeta("thinking-display-titles-2026-12-01")
          .thinking(BetaThinkingConfigAdaptive.builder()
              .display(BetaThinkingConfigAdaptive.Display.TITLES)
              .build())
          .addUserMessage("In five steps, plan a no-downtime move of a 2 TB orders table.")
          .build();

      try (var streamResponse = client.beta().messages().createStreaming(params)) {
          streamResponse.stream()
              .flatMap(event -> event.contentBlockDelta().stream())
              .forEach(event -> {
                  event.delta().thinking().ifPresent(delta -> IO.print(delta.thinking()));
                  event.delta().text().ifPresent(delta -> IO.print(delta.text()));
              });
      }
  }
  ```

  ```php PHP
  use Anthropic\Beta\Messages\BetaRawContentBlockDeltaEvent;
  use Anthropic\Beta\Messages\BetaTextDelta;
  use Anthropic\Beta\Messages\BetaThinkingDelta;
  use Anthropic\Messages\Model;

  $client = new Client();

  $stream = $client->beta->messages->createStream(
      model: Model::CLAUDE_OPUS_5_6,
      maxTokens: 16000,
      betas: ['thinking-display-titles-2026-12-01'],
      thinking: ['type' => 'adaptive', 'display' => 'titles'],
      messages: [
          ['role' => 'user', 'content' => 'In five steps, plan a no-downtime move of a 2 TB orders table.']
      ],
  );

  foreach ($stream as $event) {
      if ($event instanceof BetaRawContentBlockDeltaEvent) {
          echo match (true) {
              $event->delta instanceof BetaThinkingDelta => $event->delta->thinking,
              $event->delta instanceof BetaTextDelta => $event->delta->text,
              default => '',
          };
      }
  }
  ```

  ```ruby Ruby
  client = Anthropic::Client.new

  stream = client.beta.messages.stream(
    model: Anthropic::Model::CLAUDE_OPUS_5_6,
    max_tokens: 16000,
    betas: ["thinking-display-titles-2026-12-01"],
    thinking: { type: "adaptive", display: "titles" },
    messages: [
      { role: "user", content: "In five steps, plan a no-downtime move of a 2 TB orders table." }
    ]
  )

  stream.each do |event|
    case event
    when Anthropic::Streaming::ThinkingEvent
      print event.thinking
    when Anthropic::Streaming::TextEvent
      print event.text
    end
  end
  ```

  ```rust Rust
  use std::io::{Write, stdout};

  use anthropic::{
      Client,
      types::{
          beta::{
              AnthropicBeta,
              messages::{
                  BetaContentBlockDelta, BetaMessageParam, BetaMessageStreamEvent,
                  BetaThinkingConfigAdaptive, BetaThinkingDisplayMode, MessageCreateParams,
              },
          },
          messages::Model,
      },
  };

  #[tokio::main]
  async fn main() -> anthropic::Result<()> {
      let client = Client::from_env()?;

      let question =
          BetaMessageParam::user("In five steps, plan a no-downtime move of a 2 TB orders table.");
      let params = MessageCreateParams::builder()
          .model(Model::ClaudeOpus5_6)
          .max_tokens(16_000)
          .messages([question])
          .add_beta(AnthropicBeta::ThinkingDisplayTitles2026_12_01)
          .thinking(BetaThinkingConfigAdaptive::new().display(BetaThinkingDisplayMode::Titles))
          .build();

      let mut stream = client.beta().messages().create_stream(params).await?;
      while let Some(event) = stream.try_next().await? {
          if let BetaMessageStreamEvent::ContentBlockDelta(event) = event {
              match event.delta {
                  BetaContentBlockDelta::Thinking(delta) => print!("{}", delta.thinking),
                  BetaContentBlockDelta::Text(delta) => print!("{}", delta.text),
                  _ => {}
              }
              stdout().flush()?;
          }
      }
      Ok(())
  }
  ```
</CodeGroup>

Each title arrives as its own `thinking_delta` event and ends in a newline. Show the latest title, and skip events whose `thinking` string is empty.

```sse Output wrap
event: content_block_delta
data: {"type":"content_block_delta","index":0,"delta":{"type":"thinking_delta","thinking":"Outlining the provisioning and replication setup step.\n"}}

event: content_block_delta
data: {"type":"content_block_delta","index":0,"delta":{"type":"thinking_delta","thinking":""}}

event: content_block_delta
data: {"type":"content_block_delta","index":0,"delta":{"type":"thinking_delta","thinking":"Outlining the bulk copy and change capture step.\n"}}
```

## Best practices

* **Show your own indicator until a title arrives:** A block can have several titles or none.
* **Don’t treat a pause as a stall:** Titles can stop before the reasoning ends. To keep showing progress, add an [estimated token count](https://platform.claude.com/docs/en/build-with-claude/thinking/reference/blocks#showing-progress) to the same stream.
* **Don’t parse titles:** Their wording, number, and language can change.
* **Send the blocks back unchanged:** They work like any other `thinking` block, under the rules in [Send thinking blocks back](https://platform.claude.com/docs/en/build-with-claude/thinking/reference/blocks#send-thinking-blocks-back).

## Considerations

* **Cost:** You pay for the full thinking tokens. [Thinking pricing](https://platform.claude.com/docs/en/build-with-claude/thinking/pricing) shows how to measure them.
* **Missing beta:** Without the beta header, `"titles"` returns a 400 error. To send the header on a cloud platform, see [Beta features on other platforms](https://platform.claude.com/docs/en/api/beta-headers#beta-features-on-other-platforms).
* **Amazon Bedrock:** On the `bedrock-runtime` endpoint, Claude 4.6 and earlier models might reject the header with a 400 error. If so, omit it and use another display value.
* **HIPAA:** Titles aren’t eligible for [HIPAA readiness](https://platform.claude.com/docs/en/manage-claude/api-and-data-retention#hipaa-readiness). If your organization is HIPAA-enabled, any request that sends the titles beta header returns a 400 error. Omit the header, and use a display value other than `"titles"`.

## Reference

<CardGroup cols={2}>
  <Card title="Thinking configuration" icon="file" href="https://platform.claude.com/docs/en/build-with-claude/thinking/reference/configuration">
    The `thinking` field, what each model does with each value, display defaults, and the limits that apply with thinking.
  </Card>

  <Card title="Thinking blocks" icon="file" href="https://platform.claude.com/docs/en/build-with-claude/thinking/reference/blocks">
    The thinking and redacted thinking blocks in a response, their summaries and signatures, how they stream, and how to send them back.
  </Card>
</CardGroup>

## Availability

Thinking titles are in beta on select models and eligible for zero data retention.

### API support

* **[Messages API](https://platform.claude.com/docs/en/build-with-claude/working-with-messages)**: Stream the request, and set `thinking.display` to `"titles"`.
* **[Managed Agents](https://platform.claude.com/docs/en/managed-agents/overview)**: Not available. An agent has no `thinking` field, so it has no display setting.

#### Claude API, [Amazon Bedrock](https://platform.claude.com/docs/en/build-with-claude/claude-in-amazon-bedrock), [Claude Platform on AWS](https://platform.claude.com/docs/en/build-with-claude/claude-platform-on-aws), [Claude Models on Google Cloud (Anthropic managed)](https://platform.claude.com/docs/en/build-with-claude/claude-models-on-google-cloud/anthropic-managed), [Claude Models on Google Cloud (Google managed)](https://platform.claude.com/docs/en/build-with-claude/claude-models-on-google-cloud/google-managed), [Microsoft Foundry](https://platform.claude.com/docs/en/build-with-claude/claude-in-microsoft-foundry)

| API | Status | Models |
| ----- | ----- | ----- |
| [Messages API](https://platform.claude.com/docs/en/build-with-claude/working-with-messages) | Beta | [All models](https://platform.claude.com/docs/en/models/overview) |

#### [Amazon Bedrock (bedrock-runtime)](https://platform.claude.com/docs/en/build-with-claude/claude-on-amazon-bedrock-legacy)

| API | Status | Models |
| ----- | ----- | ----- |
| [Messages API](https://platform.claude.com/docs/en/build-with-claude/working-with-messages) | Beta | [Claude Fable 5.2](https://platform.claude.com/docs/en/models/fable-5-2/overview), [Claude Mythos 5.2](https://platform.claude.com/docs/en/models/mythos-5-2/overview), [Claude Fable 5.1](https://platform.claude.com/docs/en/models/fable-5-1/overview), [Claude Mythos 5.1](https://platform.claude.com/docs/en/models/mythos-5-1/overview), [Claude Fable 5](https://platform.claude.com/docs/en/models/fable-5/overview), [Claude Opus 5.6](https://platform.claude.com/docs/en/models/opus-5-6/overview), [Claude Opus 5.5](https://platform.claude.com/docs/en/models/opus-5-5/overview), [Claude Opus 5](https://platform.claude.com/docs/en/models/opus-5/overview), [Claude Opus 4.8](https://platform.claude.com/docs/en/models/opus-4-8/overview), [Claude Opus 4.7](https://platform.claude.com/docs/en/models/opus-4-7/overview), [Claude Sonnet 5.6](https://platform.claude.com/docs/en/models/sonnet-5-6/overview), [Claude Sonnet 5.5](https://platform.claude.com/docs/en/models/sonnet-5-5/overview), [Claude Sonnet 5](https://platform.claude.com/docs/en/models/sonnet-5/overview), [Claude Haiku 5.5](https://platform.claude.com/docs/en/models/haiku-5-5/overview) |
| [Messages API](https://platform.claude.com/docs/en/build-with-claude/working-with-messages) | Beta<sup>1</sup> | [Claude Opus 4.6](https://platform.claude.com/docs/en/models/opus-4-6/overview), [Claude Opus 4.5](https://platform.claude.com/docs/en/models/opus-4-5/overview), [Claude Sonnet 4.6](https://platform.claude.com/docs/en/models/sonnet-4-6/overview), [Claude Haiku 4.5](https://platform.claude.com/docs/en/models/haiku-4-5/overview) |

1. Claude 4.6 and earlier models might reject the beta header with a 400 error.

### Required beta headers

[Beta headers overview](https://platform.claude.com/docs/en/api/beta-headers)

Beta headers allow you to access experimental features and new model capabilities before they become part of the standard API.

* `thinking-display-titles-2026-12-01`

### Data handling

[Data handling overview](https://platform.claude.com/docs/en/manage-claude/api-and-data-retention#feature-eligibility)

| Item | Zero data retention | HIPAA |
| ----- | ----- | ----- |
| Status | Eligible (restrictions apply to [Covered Models](https://platform.claude.com/docs/en/manage-claude/api-and-data-retention#model-specific-data-retention-requirements)) | Not eligible |
| Details | — | A request from a HIPAA-enabled organization that sends the beta header returns a 400 error. |

Applicable endpoints:

* `/v1/messages` with `display: "titles"`