---
title: Turn off thinking
url: https://platform.claude.com/docs/en/build-with-claude/thinking/turn-off
description: Get an answer with no up-front thinking, on the models that allow it.
featureMetadata:
  status: stable
  zdr:
    eligibility: eligible
    note: Restrictions apply to [Covered Models](https://platform.claude.com/docs/en/manage-claude/api-and-data-retention#model-specific-data-retention-requirements).
  supportedModels:
    - claude-opus-5
    - claude-sonnet-5-5
    - claude-sonnet-5
    - claude-haiku-5-5
    - claude-haiku-4-5-20251001
    - claude-opus-4-8
    - claude-opus-4-7
    - claude-opus-4-6
    - claude-sonnet-4-6
    - claude-opus-4-5-20251101
  supportedPlatforms:
    Claude API:
      availability: stable
      note: Claude Sonnet 5.5 takes `between_tools`, at `high` effort or lower. Claude Haiku 5.5 and Claude Opus 5 take `disabled`, at `high` effort or lower.
    Amazon Bedrock:
      availability: stable
      note: Claude Sonnet 5.5 takes `between_tools`, at `high` effort or lower. Claude Haiku 5.5 and Claude Opus 5 take `disabled`, at `high` effort or lower.
    Amazon Bedrock (bedrock-runtime):
      availability: stable
      note: Claude Sonnet 5.5 takes `between_tools`, at `high` effort or lower. Claude Haiku 5.5 and Claude Opus 5 take `disabled`, at `high` effort or lower.
    Claude Platform on AWS:
      availability: stable
      note: Claude Sonnet 5.5 takes `between_tools`, at `high` effort or lower. Claude Haiku 5.5 and Claude Opus 5 take `disabled`, at `high` effort or lower.
    Claude Models on Google Cloud (Anthropic managed):
      availability: stable
      note: Claude Sonnet 5.5 takes `between_tools`, at `high` effort or lower. Claude Haiku 5.5 and Claude Opus 5 take `disabled`, at `high` effort or lower.
    Claude Models on Google Cloud (Google managed):
      availability: stable
      note: Claude Sonnet 5.5 takes `between_tools`, at `high` effort or lower. Claude Haiku 5.5 and Claude Opus 5 take `disabled`, at `high` effort or lower.
    Microsoft Foundry:
      availability: stable
      note: Claude Sonnet 5.5 takes `between_tools`, at `high` effort or lower. Claude Haiku 5.5 and Claude Opus 5 take `disabled`, at `high` effort or lower.
---

**API support**: Usage differs by product.

* **Messages API**: Set `thinking.type` to the value that the model accepts.
* **Managed Agents**: Not available. Thinking is always on. Use [Effort](https://platform.claude.com/docs/en/build-with-claude/effort) instead.

Turning off thinking makes Claude answer a request with no reasoning first. It saves time and tokens on short, routine tasks, and it lowers quality on tasks with several steps. Many models don’t allow it, and lower effort is the better first step.

## When to turn off thinking

Turn off thinking when you:

* Have measured that a short task is still too slow at `low` effort
* Run code that was built and tested with no thinking, until you can test it again

Lower [effort](https://platform.claude.com/docs/en/build-with-claude/effort) when you want faster or cheaper responses, because Claude can still think about the rare hard request. When you only want to hide thinking text from users, set `display` to `"omitted"`, one of the [display values](https://platform.claude.com/docs/en/build-with-claude/thinking/reference/configuration#display-values) in Thinking configuration. Claude Sonnet 5.6 always thinks. To move to it from thinking off, [start at `low` effort](https://platform.claude.com/docs/en/models/sonnet-5-6/migration-guide#turn-off-up-front-thinking).

Turning off thinking is available only on the Messages API. With Managed Agents, lower [effort](https://platform.claude.com/docs/en/build-with-claude/effort) on the agent’s model.

## What turning off thinking does

With thinking off, Claude starts its answer or its first tool call right away, and the response has no reasoning blocks. Effort still applies to the text and tool calls.

Available on models including Claude Sonnet 5.5 and Claude Haiku 5.5. See [Availability](https://platform.claude.com/docs/en/build-with-claude/thinking/turn-off#feature-availability) for all supported models.

## Turn off thinking for a request

Set `thinking.type` to the value that your model accepts. A model accepts one of these values or neither, and `thinking` then takes no other field.

| Value | Use when | Trade-off |
| ----- | ----- | ----- |
| `"disabled"` | The model accepts it, as Claude Haiku 5.5 does | Claude doesn’t think at any point in the turn. |
| `"between_tools"` | The model is Claude Sonnet 5.5 | Claude doesn’t think up front. [Progress updates](https://platform.claude.com/docs/en/build-with-claude/thinking/progress-updates) still arrive as thinking blocks. |

<Tabs>
  <Tab title="disabled">
    With `"disabled"`, the response has only text and tool calls.

    <CodeGroup>
      ```bash cURL wrap
      # The token comes from ant auth login. A workload or key holder sends its own credential.
      curl https://api.anthropic.com/v1/messages \
        -H "Authorization: Bearer $(ant auth print-credentials --access-token)" \
        -H "anthropic-version: 2026-10-21" \
        -H "content-type: application/json" \
        -d '{
          "model": "claude-haiku-5-5",
          "max_tokens": 1024,
          "thinking": {"type": "disabled"},
          "messages": [{
            "role": "user",
            "content": "Classify this support ticket as billing, bug, or feature request. Reply with the label only: I was charged twice for my March invoice."
          }]
        }'
      ```

      ```bash CLI
      ant messages create <<'YAML'
      model: claude-haiku-5-5
      max_tokens: 1024
      thinking:
        type: disabled
      messages:
        - role: user
          content: >-
            Classify this support ticket as billing, bug, or feature
            request. Reply with the label only: I was charged twice
            for my March invoice.
      YAML
      ```

      ```python Python
      client = anthropic.Anthropic()

      prompt = (
          "Classify this support ticket as billing, bug, or feature "
          "request. Reply with the label only: I was charged twice "
          "for my March invoice."
      )

      response = client.messages.create(
          model="claude-haiku-5-5",
          max_tokens=1024,
          thinking={"type": "disabled"},
          messages=[{"role": "user", "content": prompt}],
      )

      for block in response.content:
          if block.type == "text":
              print(block.text)
      ```

      ```typescript TypeScript
      const client = new Anthropic();

      const prompt =
        "Classify this support ticket as billing, bug, or feature " +
        "request. Reply with the label only: I was charged twice " +
        "for my March invoice.";

      const response = await client.messages.create({
        model: "claude-haiku-5-5",
        max_tokens: 1024,
        thinking: { type: "disabled" },
        messages: [{ role: "user", content: prompt }]
      });

      for (const block of response.content) {
        if (block.type === "text") {
          console.log(block.text);
        }
      }
      ```

      ```csharp C#
      AnthropicClient client = new();

      var prompt =
          "Classify this support ticket as billing, bug, or feature "
          + "request. Reply with the label only: I was charged twice "
          + "for my March invoice.";

      var response = await client.Messages.Create(new MessageCreateParams
      {
          Model = Model.ClaudeHaiku5_5,
          MaxTokens = 1024,
          Thinking = new ThinkingConfigDisabled(),
          Messages = [new UserMessageParam { Content = prompt }],
      });

      foreach (var block in response.Content)
      {
          if (block.TryPickText(out var text))
          {
              Console.WriteLine(text.Text);
          }
      }
      ```

      ```go Go
      client := anthropic.NewClient()

      prompt := "Classify this support ticket as billing, bug, or feature " +
      	"request. Reply with the label only: I was charged twice " +
      	"for my March invoice."

      thinkingOff := anthropic.NewThinkingConfigDisabledParam()
      params := anthropic.MessageNewParams{
      	Model:     anthropic.ModelClaudeHaiku5_5,
      	MaxTokens: 1024,
      	Thinking: anthropic.ThinkingConfigParamUnion{
      		OfDisabled: &thinkingOff,
      	},
      	Messages: []anthropic.MessageParam{
      		anthropic.NewUserMessage(anthropic.NewTextBlock(prompt)),
      	},
      }
      response, err := client.Messages.New(context.Background(), params)
      if err != nil {
      	log.Fatal(err)
      }

      for _, block := range response.Content {
      	if text, ok := block.AsAny().(anthropic.TextBlock); ok {
      		fmt.Println(text.Text)
      	}
      }
      ```

      ```java Java
      AnthropicClient client = AnthropicOkHttpClient.fromEnv();

      String prompt = "Classify this support ticket as billing, bug, or feature "
          + "request. Reply with the label only: I was charged twice "
          + "for my March invoice.";

      MessageCreateParams params = MessageCreateParams.builder()
          .model(Model.CLAUDE_HAIKU_5_5)
          .maxTokens(1024L)
          .thinking(ThinkingConfigDisabled.builder().build())
          .addUserMessage(prompt)
          .build();

      Message response = client.messages().create(params);

      for (var block : response.content()) {
          block.text().ifPresent(text -> IO.println(text.text()));
      }
      ```

      ```php PHP
      $client = new Client();

      $prompt = 'Classify this support ticket as billing, bug, or feature '
          . 'request. Reply with the label only: I was charged twice '
          . 'for my March invoice.';

      $response = $client->messages->create(
          model: Model::CLAUDE_HAIKU_5_5,
          maxTokens: 1024,
          thinking: ['type' => 'disabled'],
          messages: [['role' => 'user', 'content' => $prompt]],
      );

      foreach ($response->content as $block) {
          if ($block instanceof \Anthropic\Messages\TextBlock) {
              echo $block->text, PHP_EOL;
          }
      }
      ```

      ```ruby Ruby
      client = Anthropic::Client.new

      prompt = "Classify this support ticket as billing, bug, or feature " \
        "request. Reply with the label only: I was charged twice " \
        "for my March invoice."

      response = client.messages.create(
        model: Anthropic::Model::CLAUDE_HAIKU_5_5,
        max_tokens: 1024,
        thinking: {type: :disabled},
        messages: [{role: "user", content: prompt}]
      )

      response.content.each do |block|
        puts block.text if block.is_a?(Anthropic::Models::TextBlock)
      end
      ```

      ```rust Rust
      let client = Client::from_env()?;

      let prompt = "Classify this support ticket as billing, bug, or feature \
          request. Reply with the label only: I was charged twice \
          for my March invoice.";

      let params = MessageCreateParams::builder()
          .model(Model::ClaudeHaiku5_5)
          .max_tokens(1024)
          .messages([MessageParam::user(prompt)])
          .thinking(ThinkingConfigDisabled::new())
          .build();
      let response = client.messages().create(params).await?;

      // text() joins the text blocks and skips the other block types
      println!("{}", response.text());
      ```
    </CodeGroup>

    ```text Output wrap
    Billing
    ```
  </Tab>

  <Tab title="between_tools">
    With `"between_tools"`, a request with no tools returns only text.

    <CodeGroup>
      ```bash cURL wrap
      curl https://api.anthropic.com/v1/messages \
        -H "Authorization: Bearer $(ant auth print-credentials --access-token)" \
        -H "anthropic-version: 2026-10-21" \
        -H "content-type: application/json" \
        -d '{
          "model": "claude-sonnet-5-5",
          "max_tokens": 1024,
          "thinking": {"type": "between_tools"},
          "messages": [{
            "role": "user",
            "content": "Classify this support ticket as billing, bug, or feature request. Reply with the label only: I was charged twice for my March invoice."
          }]
        }'
      ```

      ```bash CLI
      ant messages create <<'YAML'
      model: claude-sonnet-5-5
      max_tokens: 1024
      thinking:
        type: between_tools
      messages:
        - role: user
          content: >-
            Classify this support ticket as billing, bug, or feature
            request. Reply with the label only: I was charged twice
            for my March invoice.
      YAML
      ```

      ```python Python
      client = anthropic.Anthropic()

      prompt = (
          "Classify this support ticket as billing, bug, or feature "
          "request. Reply with the label only: I was charged twice "
          "for my March invoice."
      )

      response = client.messages.create(
          model="claude-sonnet-5-5",
          max_tokens=1024,
          thinking={"type": "between_tools"},
          messages=[{"role": "user", "content": prompt}],
      )

      for block in response.content:
          if block.type == "text":
              print(block.text)
      ```

      ```typescript TypeScript
      const client = new Anthropic();

      const prompt =
        "Classify this support ticket as billing, bug, or feature " +
        "request. Reply with the label only: I was charged twice " +
        "for my March invoice.";

      const response = await client.messages.create({
        model: "claude-sonnet-5-5",
        max_tokens: 1024,
        thinking: { type: "between_tools" },
        messages: [{ role: "user", content: prompt }]
      });

      for (const block of response.content) {
        if (block.type === "text") {
          console.log(block.text);
        }
      }
      ```

      ```csharp C#
      AnthropicClient client = new();

      var prompt =
          "Classify this support ticket as billing, bug, or feature "
          + "request. Reply with the label only: I was charged twice "
          + "for my March invoice.";

      var response = await client.Messages.Create(new MessageCreateParams
      {
          Model = Model.ClaudeSonnet5_5,
          MaxTokens = 1024,
          Thinking = new ThinkingConfigBetweenTools(),
          Messages = [new UserMessageParam { Content = prompt }],
      });

      foreach (var block in response.Content)
      {
          if (block.TryPickText(out var text))
          {
              Console.WriteLine(text.Text);
          }
      }
      ```

      ```go Go
      client := anthropic.NewClient()

      prompt := "Classify this support ticket as billing, bug, or feature " +
      	"request. Reply with the label only: I was charged twice " +
      	"for my March invoice."

      thinkingOff := anthropic.NewThinkingConfigBetweenToolsParam()
      params := anthropic.MessageNewParams{
      	Model:     anthropic.ModelClaudeSonnet5_5,
      	MaxTokens: 1024,
      	Thinking: anthropic.ThinkingConfigParamUnion{
      		OfBetweenTools: &thinkingOff,
      	},
      	Messages: []anthropic.MessageParam{
      		anthropic.NewUserMessage(anthropic.NewTextBlock(prompt)),
      	},
      }
      response, err := client.Messages.New(context.Background(), params)
      if err != nil {
      	log.Fatal(err)
      }

      for _, block := range response.Content {
      	if text, ok := block.AsAny().(anthropic.TextBlock); ok {
      		fmt.Println(text.Text)
      	}
      }
      ```

      ```java Java
      AnthropicClient client = AnthropicOkHttpClient.fromEnv();

      String prompt = "Classify this support ticket as billing, bug, or feature "
          + "request. Reply with the label only: I was charged twice "
          + "for my March invoice.";

      MessageCreateParams params = MessageCreateParams.builder()
          .model(Model.CLAUDE_SONNET_5_5)
          .maxTokens(1024L)
          .thinking(ThinkingConfigBetweenTools.builder().build())
          .addUserMessage(prompt)
          .build();

      Message response = client.messages().create(params);

      for (var block : response.content()) {
          block.text().ifPresent(text -> IO.println(text.text()));
      }
      ```

      ```php PHP
      $client = new Client();

      $prompt = 'Classify this support ticket as billing, bug, or feature '
          . 'request. Reply with the label only: I was charged twice '
          . 'for my March invoice.';

      $response = $client->messages->create(
          model: Model::CLAUDE_SONNET_5_5,
          maxTokens: 1024,
          thinking: ['type' => 'between_tools'],
          messages: [['role' => 'user', 'content' => $prompt]],
      );

      foreach ($response->content as $block) {
          if ($block instanceof \Anthropic\Messages\TextBlock) {
              echo $block->text, PHP_EOL;
          }
      }
      ```

      ```ruby Ruby
      client = Anthropic::Client.new

      prompt = "Classify this support ticket as billing, bug, or feature " \
        "request. Reply with the label only: I was charged twice " \
        "for my March invoice."

      response = client.messages.create(
        model: Anthropic::Model::CLAUDE_SONNET_5_5,
        max_tokens: 1024,
        thinking: {type: :between_tools},
        messages: [{role: "user", content: prompt}]
      )

      response.content.each do |block|
        puts block.text if block.is_a?(Anthropic::Models::TextBlock)
      end
      ```

      ```rust Rust
      let client = Client::from_env()?;

      let prompt = "Classify this support ticket as billing, bug, or feature \
          request. Reply with the label only: I was charged twice \
          for my March invoice.";

      let params = MessageCreateParams::builder()
          .model(Model::ClaudeSonnet5_5)
          .max_tokens(1024)
          .messages([MessageParam::user(prompt)])
          .thinking(ThinkingConfigBetweenTools::new())
          .build();
      let response = client.messages().create(params).await?;

      // text() joins the text blocks and skips the other block types
      println!("{}", response.text());
      ```
    </CodeGroup>

    ```text Output wrap
    billing
    ```
  </Tab>
</Tabs>

## Check which value a model accepts

Read `capabilities.thinking.types` from the [Models API](https://platform.claude.com/docs/en/models/overview#using-the-models-api) before you send a request. A value whose `supported` is `false` returns a 400 error.

<CodeGroup>
  ```bash cURL
  curl https://api.anthropic.com/v1/models/claude-haiku-5-5 \
    -H "Authorization: Bearer $(ant auth print-credentials --access-token)" \
    -H "anthropic-version: 2026-10-21"
  ```

  ```bash CLI
  ant models retrieve --model-id claude-haiku-5-5
  ```

  ```python Python
  client = anthropic.Anthropic()

  model = client.models.retrieve("claude-haiku-5-5")

  if model.capabilities:
      types = model.capabilities.thinking.types
      print("disabled:", types.disabled.supported)
      print("between_tools:", types.between_tools.supported)
  ```

  ```typescript TypeScript
  const client = new Anthropic();

  const model = await client.models.retrieve("claude-haiku-5-5");

  if (model.capabilities) {
    const types = model.capabilities.thinking.types;
    console.log("disabled:", types.disabled.supported);
    console.log("between_tools:", types.between_tools.supported);
  }
  ```

  ```csharp C#
  AnthropicClient client = new();

  var model = await client.Models.Retrieve("claude-haiku-5-5");

  if (model.Capabilities is { } capabilities)
  {
      var types = capabilities.Thinking.Types;
      Console.WriteLine($"disabled: {types.Disabled.Supported}");
      Console.WriteLine($"between_tools: {types.BetweenTools.Supported}");
  }
  ```

  ```go Go
  client := anthropic.NewClient()

  ctx := context.Background()
  model, err := client.Models.Get(
  	ctx, string(anthropic.ModelClaudeHaiku5_5), anthropic.ModelGetParams{},
  )
  if err != nil {
  	log.Fatal(err)
  }

  types := model.Capabilities.Thinking.Types
  fmt.Println("disabled:", types.Disabled.Supported)
  fmt.Println("between_tools:", types.BetweenTools.Supported)
  ```

  ```java Java
  AnthropicClient client = AnthropicOkHttpClient.fromEnv();

  ModelInfo model = client.models().retrieve("claude-haiku-5-5");

  model.capabilities().ifPresent(capabilities -> {
      var types = capabilities.thinking().types();
      IO.println("disabled: " + types.disabled().supported());
      IO.println("between_tools: " + types.betweenTools().supported());
  });
  ```

  ```php PHP
  $client = new Client();

  $model = $client->models->retrieve('claude-haiku-5-5');

  if ($model->capabilities !== null) {
      $types = $model->capabilities->thinking->types;
      echo 'disabled: ', json_encode($types->disabled->supported), PHP_EOL;
      echo 'between_tools: ',
          json_encode($types->betweenTools->supported), PHP_EOL;
  }
  ```

  ```ruby Ruby
  client = Anthropic::Client.new

  model = client.models.retrieve("claude-haiku-5-5")

  if (capabilities = model.capabilities)
    types = capabilities.thinking.types
    puts "disabled: #{types.disabled.supported}"
    puts "between_tools: #{types.between_tools.supported}"
  end
  ```

  ```rust Rust
  let client = Client::from_env()?;

  let model = client.models().retrieve("claude-haiku-5-5").await?;

  if let Some(capabilities) = model.capabilities {
      let types = capabilities.thinking.types;
      let disabled = types.disabled.is_some_and(|support| support.supported);
      let between_tools = types.between_tools.is_some_and(|support| support.supported);
      println!("disabled: {disabled}");
      println!("between_tools: {between_tools}");
  }
  ```
</CodeGroup>

## Considerations

* **Quality:** With no thinking, Claude can skip a tool call that it needs or write a tool call as plain text. [Turn off thinking troubleshooting](https://platform.claude.com/docs/en/build-with-claude/thinking/turn-off/troubleshooting) has the fixes.
* **Effort limit:** Several models turn off thinking only at `high` effort or lower, and effort can’t change partway through a conversation on them. [Thinking types by model](https://platform.claude.com/docs/en/build-with-claude/thinking/reference/configuration#thinking-types-by-model), in Thinking configuration, names them.
* **Timing:** Change `thinking.type` between turns, not during a tool loop. A change also makes cached messages miss, and [blocks kept from earlier turns](https://platform.claude.com/docs/en/build-with-claude/thinking/reference/context-and-caching#blocks-kept-by-model) are still billed as input.
* **Conflicts:** [Thinking block clearing](https://platform.claude.com/docs/en/build-with-claude/context-editing#thinking-block-clearing) and the `block_binding` field of [preserved thinking](https://platform.claude.com/docs/en/build-with-claude/preserved-thinking/prefix-checks#preserved-thinking-controls) return a 400 error with thinking off.
* **Portability:** Code that turns off thinking fails on a model that always thinks. Low effort works on both.

## More on turning off thinking

<CardGroup cols={2}>
  <Card title="Troubleshooting" icon="tool" href="https://platform.claude.com/docs/en/build-with-claude/thinking/turn-off/troubleshooting">
    Fix errors about `"disabled"` and `"between_tools"`, and output problems when thinking is off.
  </Card>
</CardGroup>

## Availability

Turning off thinking is available on select models and eligible for zero data retention and HIPAA readiness.

### API support

* **[Messages API](https://platform.claude.com/docs/en/build-with-claude/working-with-messages)**: Set `thinking.type` to the value that the model accepts.
* **[Managed Agents](https://platform.claude.com/docs/en/managed-agents/overview)**: Not available. Thinking is always on. Use [Effort](https://platform.claude.com/docs/en/build-with-claude/effort) instead.

#### Claude API, [Amazon Bedrock (bedrock-runtime)](https://platform.claude.com/docs/en/build-with-claude/claude-on-amazon-bedrock-legacy), [Claude Platform on AWS](https://platform.claude.com/docs/en/build-with-claude/claude-platform-on-aws), [Claude Models on Google Cloud (Anthropic managed)](https://platform.claude.com/docs/en/build-with-claude/claude-models-on-google-cloud/anthropic-managed), [Claude Models on Google Cloud (Google managed)](https://platform.claude.com/docs/en/build-with-claude/claude-models-on-google-cloud/google-managed), [Microsoft Foundry (hosted on Anthropic)](https://platform.claude.com/docs/en/build-with-claude/claude-in-microsoft-foundry)

| API | Status | Models |
| ----- | ----- | ----- |
| [Messages API](https://platform.claude.com/docs/en/build-with-claude/working-with-messages) | Available<sup>1</sup> | [Claude Opus 5](https://platform.claude.com/docs/en/models/opus-5/overview), [Claude Haiku 5.5](https://platform.claude.com/docs/en/models/haiku-5-5/overview) |
| [Messages API](https://platform.claude.com/docs/en/build-with-claude/working-with-messages) | Available | [Claude Opus 4.8](https://platform.claude.com/docs/en/models/opus-4-8/overview), [Claude Opus 4.7](https://platform.claude.com/docs/en/models/opus-4-7/overview), [Claude Opus 4.6](https://platform.claude.com/docs/en/models/opus-4-6/overview), [Claude Opus 4.5](https://platform.claude.com/docs/en/models/opus-4-5/overview), [Claude Sonnet 5](https://platform.claude.com/docs/en/models/sonnet-5/overview), [Claude Sonnet 4.6](https://platform.claude.com/docs/en/models/sonnet-4-6/overview), [Claude Haiku 4.5](https://platform.claude.com/docs/en/models/haiku-4-5/overview) |
| [Messages API](https://platform.claude.com/docs/en/build-with-claude/working-with-messages) | Available<sup>2</sup> | [Claude Sonnet 5.5](https://platform.claude.com/docs/en/models/sonnet-5-5/overview) |

1. Claude Haiku 5.5 and Claude Opus 5 take `disabled`, at `high` effort or lower.
2. Claude Sonnet 5.5 takes `between_tools`, at `high` effort or lower.

#### [Amazon Bedrock](https://platform.claude.com/docs/en/build-with-claude/claude-in-amazon-bedrock)

| API | Status | Models |
| ----- | ----- | ----- |
| [Messages API](https://platform.claude.com/docs/en/build-with-claude/working-with-messages) | Available<sup>1</sup> | Claude Opus 5, Claude Haiku 5.5 |
| [Messages API](https://platform.claude.com/docs/en/build-with-claude/working-with-messages) | Available | Claude Opus 4.8, Claude Opus 4.7, Claude Sonnet 5, Claude Haiku 4.5 |
| [Messages API](https://platform.claude.com/docs/en/build-with-claude/working-with-messages) | Available<sup>2</sup> | Claude Sonnet 5.5 |

1. Claude Haiku 5.5 and Claude Opus 5 take `disabled`, at `high` effort or lower.
2. Claude Sonnet 5.5 takes `between_tools`, at `high` effort or lower.

#### [Microsoft Foundry (hosted on Azure)](https://platform.claude.com/docs/en/build-with-claude/claude-in-microsoft-foundry)

| API | Status | Models |
| ----- | ----- | ----- |
| [Messages API](https://platform.claude.com/docs/en/build-with-claude/working-with-messages) | Available<sup>1</sup> | Claude Opus 5, Claude Haiku 5.5 |
| [Messages API](https://platform.claude.com/docs/en/build-with-claude/working-with-messages) | Available | Claude Opus 4.8, Claude Sonnet 5, Claude Haiku 4.5 |
| [Messages API](https://platform.claude.com/docs/en/build-with-claude/working-with-messages) | Available<sup>2</sup> | Claude Sonnet 5.5 |

1. Claude Haiku 5.5 and Claude Opus 5 take `disabled`, at `high` effort or lower.
2. Claude Sonnet 5.5 takes `between_tools`, at `high` effort or lower.

### Data handling

[Data handling overview](https://platform.claude.com/docs/en/manage-claude/api-and-data-retention#feature-eligibility)

| Item | Zero data retention | HIPAA |
| ----- | ----- | ----- |
| Status | Eligible (restrictions apply to [Covered Models](https://platform.claude.com/docs/en/manage-claude/api-and-data-retention#model-specific-data-retention-requirements)) | Eligible |
| Details | — | Thinking titles aren’t HIPAA eligible. A request from a HIPAA-enabled organization that sends the `thinking-display-titles-2026-12-01` beta header returns a 400 error. |

Applicable endpoints:

* `/v1/messages` with `thinking`