---
title: Build an agent that thinks across tool calls
url: https://platform.claude.com/docs/en/build-with-claude/thinking/examples/think-with-tools-across-turns
description: Build a small inventory agent that reasons between tool calls and keeps its reasoning from one turn to the next.
featureMetadata:
  status: stable
  zdr:
    eligibility: eligible
    note: Restrictions apply to [Covered Models](https://platform.claude.com/docs/en/manage-claude/api-and-data-retention#model-specific-data-retention-requirements).
  supportedModels:
    - claude-fable-5-2
    - claude-mythos-5-2
    - claude-fable-5-1
    - claude-mythos-5-1
    - claude-fable-5
    - claude-mythos-5
    - claude-mythos-preview
    - claude-opus-5-6
    - claude-opus-5-5
    - claude-opus-5
    - claude-sonnet-5-6
    - claude-sonnet-5-5
    - claude-sonnet-5
    - claude-haiku-5-5
    - claude-haiku-4-5-20251001
    - claude-opus-4-8
    - claude-opus-4-7
    - claude-opus-4-6
    - claude-sonnet-4-6
    - claude-opus-4-5-20251101
  supportedPlatforms:
    Claude API: stable
    Amazon Bedrock: stable
    Amazon Bedrock (bedrock-runtime): stable
    Claude Platform on AWS: stable
    Claude Models on Google Cloud (Anthropic managed): stable
    Claude Models on Google Cloud (Google managed): stable
    Microsoft Foundry: stable
---

Let Claude help you with this page

Follow along with this tutorial:

```text
/claude-api walk me through building an agent that thinks across tool calls, as https://platform.claude.com/docs/en/build-with-claude/thinking/examples/think-with-tools-across-turns describes
```

Explain it:

```text
Read https://platform.claude.com/docs/en/build-with-claude/thinking/examples/think-with-tools-across-turns and explain how thinking works with tool calls
```

You build an agent that answers questions about a shop’s stock by looking up records with one tool. Along the way, you see where [thinking](https://platform.claude.com/docs/en/build-with-claude/thinking) shows up in a tool loop, what to send back, and what it costs. The records are made up, and the thinking and answer text in each output is an illustration.

## Prerequisites

* The [SDK](https://platform.claude.com/docs/en/cli-sdks-libraries/overview) for your language
* A credential for the Claude API, from [Authentication](https://platform.claude.com/docs/en/manage-claude/authentication)

## Ask a question with a tool available

Define a `get_record` tool and send a question with adaptive thinking. Set `display` to `"summarized"` so that thinking blocks have text to print. The system prompt asks Claude to reflect before it acts.

<CodeGroup>
  ```bash cURL wrap
  # The token comes from ant auth login. A workload or key holder sends its own credential.
  curl https://api.anthropic.com/v1/messages \
    -H "Authorization: Bearer $(ant auth print-credentials --access-token)" \
    -H "anthropic-version: 2026-10-21" \
    -H "content-type: application/json" \
    -d '{
      "model": "claude-opus-5-6",
      "max_tokens": 16000,
      "thinking": {"type": "adaptive", "display": "summarized"},
      "system": "After each tool result, reflect on what it shows and plan your next step before you act.",
      "tools": [{
        "name": "get_record",
        "description": "Get a product or supplier record by ID.",
        "input_schema": {
          "type": "object",
          "properties": {"id": {"type": "string"}},
          "required": ["id"]
        }
      }],
      "messages": [
        {"role": "user", "content": "Will product MUG-7 sell out before a reorder lands?"}
      ]
    }'
  ```

  ```bash CLI wrap
  ant messages create <<'YAML'
  model: claude-opus-5-6
  max_tokens: 16000
  thinking:
    type: adaptive
    display: summarized
  system: >-
    After each tool result, reflect on what it shows and
    plan your next step before you act.
  tools:
    - name: get_record
      description: Get a product or supplier record by ID.
      input_schema:
        type: object
        properties:
          id: {type: string}
        required: [id]
  messages:
    - role: user
      content: Will product MUG-7 sell out before a reorder lands?
  YAML
  ```

  ```python Python
  client = anthropic.Anthropic()

  get_record: ToolParam = {
      "name": "get_record",
      "description": "Get a product or supplier record by ID.",
      "input_schema": {
          "type": "object",
          "properties": {"id": {"type": "string"}},
          "required": ["id"],
      },
  }

  SYSTEM = (
      "After each tool result, reflect on what it shows and "
      "plan your next step before you act."
  )

  messages: list[MessageParam] = []


  def send() -> Message:
      response = client.messages.create(
          model="claude-opus-5-6",
          max_tokens=16000,
          thinking={"type": "adaptive", "display": "summarized"},
          system=SYSTEM,
          tools=[get_record],
          messages=messages,
      )
      for block in response.content:
          match block.type:
              case "thinking" if block.thinking:
                  print(f"[thinking] {block.thinking}")
              case "tool_use":
                  print(f"[tool_use] {block.input['id']}")
              case "text":
                  print(f"[text] {block.text}")
      return response


  def ask(question: str) -> None:
      print(f"> {question}")
      messages.append({"role": "user", "content": question})
      send()


  ask("Will product MUG-7 sell out before a reorder lands?")
  ```

  ```typescript TypeScript
  const client = new Anthropic();

  const getRecord: Anthropic.Tool = {
    name: "get_record",
    description: "Get a product or supplier record by ID.",
    input_schema: {
      type: "object",
      properties: { id: { type: "string" } },
      required: ["id"]
    }
  };

  const system =
    "After each tool result, reflect on what it shows and " +
    "plan your next step before you act.";

  const messages: Anthropic.MessageParam[] = [];

  async function send(): Promise<Anthropic.Message> {
    const response = await client.messages.create({
      model: "claude-opus-5-6",
      max_tokens: 16000,
      thinking: { type: "adaptive", display: "summarized" },
      system,
      tools: [getRecord],
      messages
    });
    for (const block of response.content) {
      switch (block.type) {
        case "thinking":
          if (block.thinking) {
            console.log(`[thinking] ${block.thinking}`);
          }
          break;
        case "tool_use":
          console.log(`[tool_use] ${(block.input as { id: string }).id}`);
          break;
        case "text":
          console.log(`[text] ${block.text}`);
          break;
      }
    }
    return response;
  }

  async function ask(question: string): Promise<void> {
    console.log(`> ${question}`);
    messages.push({ role: "user", content: question });
    await send();
  }

  await ask("Will product MUG-7 sell out before a reorder lands?");
  ```

  ```csharp C#
  AnthropicClient client = new();

  var getRecord = new Tool
  {
      Name = "get_record",
      Description = "Get a product or supplier record by ID.",
      InputSchema = new InputSchema
      {
          Properties = new Dictionary<string, JsonElement>
          {
              ["id"] = JsonSerializer.SerializeToElement(
                  new { type = "string" }),
          },
          Required = ["id"],
      },
  };

  const string SystemPrompt =
      "After each tool result, reflect on what it shows and "
      + "plan your next step before you act.";

  List<MessageParam> messages = [];

  async Task<Message> Send()
  {
      var response = await client.Messages.Create(new MessageCreateParams
      {
          Model = Model.ClaudeOpus5_6,
          MaxTokens = 16000,
          Thinking = new ThinkingConfigAdaptive
          {
              Display = Display.Summarized,
          },
          System = SystemPrompt,
          Tools = [getRecord],
          Messages = messages,
      });
      foreach (var block in response.Content)
      {
          if (block.TryPickThinking(out var thinking)
              && thinking.Thinking != "")
              Console.WriteLine($"[thinking] {thinking.Thinking}");
          else if (block.TryPickToolUse(out var toolUse))
              Console.WriteLine($"[tool_use] {toolUse.Input["id"]}");
          else if (block.TryPickText(out var text))
              Console.WriteLine($"[text] {text.Text}");
      }
      return response;
  }

  async Task Ask(string question)
  {
      Console.WriteLine($"> {question}");
      messages.Add(new UserMessageParam { Content = question });
      await Send();
  }

  await Ask("Will product MUG-7 sell out before a reorder lands?");
  ```

  ```go Go
  var client = anthropic.NewClient()

  var getRecord = anthropic.ToolParam{
  	Name: "get_record",
  	Description: anthropic.String(
  		"Get a product or supplier record by ID.",
  	),
  	InputSchema: anthropic.ToolInputSchemaParam{
  		Properties: map[string]any{
  			"id": map[string]any{"type": "string"},
  		},
  		Required: []string{"id"},
  	},
  }

  const systemPrompt = "After each tool result, reflect on what it shows " +
  	"and plan your next step before you act."

  var messages []anthropic.MessageParam

  func recordID(toolUse anthropic.ToolUseBlock) string {
  	var input struct {
  		ID string `json:"id"`
  	}
  	if err := json.Unmarshal(toolUse.Input, &input); err != nil {
  		log.Fatal(err)
  	}
  	return input.ID
  }

  func send() *anthropic.Message {
  	ctx := context.Background()
  	adaptive := &anthropic.ThinkingConfigAdaptiveParam{
  		Display: anthropic.ThinkingConfigAdaptiveDisplaySummarized,
  	}
  	response, err := client.Messages.New(ctx, anthropic.MessageNewParams{
  		Model:     anthropic.ModelClaudeOpus5_6,
  		MaxTokens: 16000,
  		Thinking: anthropic.ThinkingConfigParamUnion{
  			OfAdaptive: adaptive,
  		},
  		System:   []anthropic.TextBlockParam{{Text: systemPrompt}},
  		Tools:    []anthropic.ToolUnionParam{{OfTool: &getRecord}},
  		Messages: messages,
  	})
  	if err != nil {
  		log.Fatal(err)
  	}
  	for _, block := range response.Content {
  		switch block := block.AsAny().(type) {
  		case anthropic.ThinkingBlock:
  			if block.Thinking != "" {
  				fmt.Println("[thinking]", block.Thinking)
  			}
  		case anthropic.ToolUseBlock:
  			fmt.Println("[tool_use]", recordID(block))
  		case anthropic.TextBlock:
  			fmt.Println("[text]", block.Text)
  		}
  	}
  	return response
  }

  func ask(question string) {
  	fmt.Println(">", question)
  	messages = append(
  		messages,
  		anthropic.NewUserMessage(anthropic.NewTextBlock(question)),
  	)
  	send()
  }

  func main() {
  	ask("Will product MUG-7 sell out before a reorder lands?")
  }
  ```

  ```java Java
  final AnthropicClient client = AnthropicOkHttpClient.fromEnv();

  final Tool getRecord = Tool.builder()
      .name("get_record")
      .description("Get a product or supplier record by ID.")
      .inputSchema(Tool.InputSchema.builder()
          .properties(
              JsonValue.from(Map.of("id", Map.of("type", "string"))))
          .required(List.of("id"))
          .build())
      .build();

  // The builder holds the messages of the conversation
  final MessageCreateParams.Builder params = MessageCreateParams.builder()
      .model(Model.CLAUDE_OPUS_5_6)
      .maxTokens(16000L)
      .thinking(ThinkingConfigAdaptive.builder()
          .display(ThinkingConfigAdaptive.Display.SUMMARIZED)
          .build())
      .system("After each tool result, reflect on what it shows and "
          + "plan your next step before you act.")
      .addTool(getRecord);

  String recordId(ToolUseBlock toolUse) {
      return String.valueOf(toolUse._input().convert(Map.class).get("id"));
  }

  Message send() {
      Message response = client.messages().create(params.build());
      for (var block : response.content()) {
          block.thinking()
              .filter(thinking -> !thinking.thinking().isEmpty())
              .ifPresent(thinking ->
                  IO.println("[thinking] " + thinking.thinking()));
          block.toolUse()
              .ifPresent(call -> IO.println("[tool_use] " + recordId(call)));
          block.text()
              .ifPresent(text -> IO.println("[text] " + text.text()));
      }
      return response;
  }

  void ask(String question) {
      IO.println("> " + question);
      params.addUserMessage(question);
      send();
  }

  void main() {
      ask("Will product MUG-7 sell out before a reorder lands?");
  }
  ```

  ```php PHP
  $client = new Client();

  const GET_RECORD = [
      'name' => 'get_record',
      'description' => 'Get a product or supplier record by ID.',
      'inputSchema' => [
          'type' => 'object',
          'properties' => ['id' => ['type' => 'string']],
          'required' => ['id'],
      ],
  ];

  const SYSTEM = 'After each tool result, reflect on what it shows and '
      . 'plan your next step before you act.';

  $messages = [];

  /** @param list<UserMessageParam> $messages */
  function send(Client $client, array $messages): Message
  {
      $response = $client->messages->create(
          model: Model::CLAUDE_OPUS_5_6,
          maxTokens: 16000,
          thinking: ['type' => 'adaptive', 'display' => 'summarized'],
          system: SYSTEM,
          tools: [GET_RECORD],
          messages: $messages,
      );
      foreach ($response->content as $block) {
          switch (true) {
              case $block instanceof \Anthropic\Messages\ThinkingBlock:
                  if ($block->thinking !== '') {
                      echo "[thinking] {$block->thinking}\n";
                  }
                  break;
              case $block instanceof \Anthropic\Messages\ToolUseBlock:
                  /** @var array{id: string} $input */
                  $input = $block->input;
                  echo "[tool_use] {$input['id']}\n";
                  break;
              case $block instanceof \Anthropic\Messages\TextBlock:
                  echo "[text] {$block->text}\n";
                  break;
          }
      }

      return $response;
  }

  /** @param list<UserMessageParam> $messages */
  function ask(Client $client, array &$messages, string $question): void
  {
      echo "> {$question}\n";
      $messages[] = UserMessageParam::with(content: $question);
      send($client, $messages);
  }

  ask(
      $client,
      $messages,
      'Will product MUG-7 sell out before a reorder lands?',
  );
  ```

  ```ruby Ruby
  CLIENT = Anthropic::Client.new

  GET_RECORD = {
    name: "get_record",
    description: "Get a product or supplier record by ID.",
    input_schema: {
      type: "object",
      properties: {id: {type: "string"}},
      required: ["id"]
    }
  }

  SYSTEM = "After each tool result, reflect on what it shows and " \
    "plan your next step before you act."

  def send_request(messages)
    response = CLIENT.messages.create(
      model: Anthropic::Model::CLAUDE_OPUS_5_6,
      max_tokens: 16_000,
      thinking: {type: :adaptive, display: :summarized},
      system_: SYSTEM,
      tools: [GET_RECORD],
      messages: messages
    )
    response.content.each do |block|
      case block
      when Anthropic::Models::ThinkingBlock
        puts "[thinking] #{block.thinking}" unless block.thinking.empty?
      when Anthropic::Models::ToolUseBlock
        puts "[tool_use] #{block.input[:id]}"
      when Anthropic::Models::TextBlock
        puts "[text] #{block.text}"
      end
    end
    response
  end

  def ask(messages, question)
    puts "> #{question}"
    messages << {role: "user", content: question}
    send_request(messages)
  end

  messages = []
  ask(messages, "Will product MUG-7 sell out before a reorder lands?")
  ```

  ```rust Rust
  // cargo add anthropic schemars serde \
  //   --features anthropic/schemars,serde/derive
  // ...
  #[derive(Deserialize, JsonSchema)]
  struct GetRecord {
      id: String,
  }

  const SYSTEM: &str = "After each tool result, reflect on what it shows \
      and plan your next step before you act.";

  async fn send(client: &Client, params: &MessageCreateParams) -> anthropic::Result<Message> {
      let response = client.messages().create(params).await?;
      for block in &response.content {
          match block {
              ContentBlock::Thinking(block) if !block.thinking.is_empty() => {
                  println!("[thinking] {}", block.thinking)
              }
              ContentBlock::ToolUse(block) => {
                  let GetRecord { id } = block.parse_input()?;
                  println!("[tool_use] {id}")
              }
              ContentBlock::Text(block) => {
                  println!("[text] {}", block.text)
              }
              _ => {}
          }
      }
      Ok(response)
  }

  async fn ask(
      client: &Client,
      params: &mut MessageCreateParams,
      question: &str,
  ) -> anthropic::Result<()> {
      println!("> {question}");
      params.messages.push(MessageParam::user(question));
      send(client, params).await?;
      Ok(())
  }

  #[tokio::main]
  async fn main() -> anthropic::Result<()> {
      let client = Client::from_env()?;

      let tool = Tool::for_type::<GetRecord>("get_record")
          .description("Get a product or supplier record by ID.");
      let thinking = ThinkingConfigAdaptive::new().display(ThinkingDisplayMode::Summarized);

      // The params hold the messages of the conversation
      let mut params = MessageCreateParams::builder()
          .model(Model::ClaudeOpus5_6)
          .max_tokens(16_000)
          .messages([])
          .thinking(thinking)
          .system(SYSTEM)
          .add_tool(tool)
          .build();

      ask(
          &client,
          &mut params,
          "Will product MUG-7 sell out before a reorder lands?",
      )
      .await?;
      Ok(())
  }
  ```
</CodeGroup>

```text Output wrap
> Will product MUG-7 sell out before a reorder lands?
[thinking] I need the stock and sales for MUG-7 first.
[text] I'll start with the product record.
[tool_use] MUG-7
```

The response ends with a tool call and has no answer. The thinking block comes first, when there’s one. Claude can skip it when the next step is obvious. A note before the call prints as text, or as thinking when it’s a [progress update](https://platform.claude.com/docs/en/build-with-claude/thinking/progress-updates).

## Return tool results with the thinking

The program stops at the first call. Add a loop that runs each call and returns the result. Before the result, add the whole response to `messages`, so that its thinking blocks go back unchanged.

<CodeGroup exclude="shell">
  ```python Python
  client = anthropic.Anthropic()

  RECORDS = {
      "MUG-7": "stock: 140, weekly sales: 45, supplier: SUP-2",
      "MUG-9": "stock: 300, weekly sales: 30, supplier: SUP-2",
      "SUP-2": "lead time: 4 weeks, minimum order: 200 units",
  }

  get_record: ToolParam = {
      "name": "get_record",
      "description": "Get a product or supplier record by ID.",
      "input_schema": {
          "type": "object",
          "properties": {"id": {"type": "string"}},
          "required": ["id"],
      },
  }

  SYSTEM = (
      "After each tool result, reflect on what it shows and "
      "plan your next step before you act."
  )

  messages: list[MessageParam] = []


  def send() -> Message:
      response = client.messages.create(
          model="claude-opus-5-6",
          max_tokens=16000,
          thinking={"type": "adaptive", "display": "summarized"},
          system=SYSTEM,
          tools=[get_record],
          messages=messages,
      )
      for block in response.content:
          match block.type:
              case "thinking" if block.thinking:
                  print(f"[thinking] {block.thinking}")
              case "tool_use":
                  print(f"[tool_use] {block.input['id']}")
              case "text":
                  print(f"[text] {block.text}")
      return response


  def ask(question: str) -> None:
      print(f"> {question}")
      messages.append({"role": "user", "content": question})
      while True:
          response = send()
          # Send the response back whole, thinking blocks included
          messages.append({"role": "assistant", "content": response.content})
          if response.stop_reason != "tool_use":
              break
          results: list[ToolResultBlockParam] = [
              {
                  "type": "tool_result",
                  "tool_use_id": block.id,
                  "content": RECORDS.get(str(block.input["id"]), "Not found"),
              }
              for block in response.content
              if block.type == "tool_use"
          ]
          messages.append({"role": "user", "content": results})


  ask("Will product MUG-7 sell out before a reorder lands?")
  ```

  ```typescript TypeScript
  const client = new Anthropic();

  const records: Record<string, string> = {
    "MUG-7": "stock: 140, weekly sales: 45, supplier: SUP-2",
    "MUG-9": "stock: 300, weekly sales: 30, supplier: SUP-2",
    "SUP-2": "lead time: 4 weeks, minimum order: 200 units"
  };

  const getRecord: Anthropic.Tool = {
    name: "get_record",
    description: "Get a product or supplier record by ID.",
    input_schema: {
      type: "object",
      properties: { id: { type: "string" } },
      required: ["id"]
    }
  };

  const system =
    "After each tool result, reflect on what it shows and " +
    "plan your next step before you act.";

  const messages: Anthropic.MessageParam[] = [];

  async function send(): Promise<Anthropic.Message> {
    const response = await client.messages.create({
      model: "claude-opus-5-6",
      max_tokens: 16000,
      thinking: { type: "adaptive", display: "summarized" },
      system,
      tools: [getRecord],
      messages
    });
    for (const block of response.content) {
      switch (block.type) {
        case "thinking":
          if (block.thinking) {
            console.log(`[thinking] ${block.thinking}`);
          }
          break;
        case "tool_use":
          console.log(`[tool_use] ${(block.input as { id: string }).id}`);
          break;
        case "text":
          console.log(`[text] ${block.text}`);
          break;
      }
    }
    return response;
  }

  async function ask(question: string): Promise<void> {
    console.log(`> ${question}`);
    messages.push({ role: "user", content: question });
    while (true) {
      const response = await send();
      // Send the response back whole, thinking blocks included
      messages.push({ role: "assistant", content: response.content });
      if (response.stop_reason !== "tool_use") {
        break;
      }
      const results: Anthropic.ToolResultBlockParam[] = [];
      for (const block of response.content) {
        if (block.type !== "tool_use") {
          continue;
        }
        const { id } = block.input as { id: string };
        results.push({
          type: "tool_result",
          tool_use_id: block.id,
          content: records[id] ?? "Not found"
        });
      }
      messages.push({ role: "user", content: results });
    }
  }

  await ask("Will product MUG-7 sell out before a reorder lands?");
  ```

  ```csharp C#
  AnthropicClient client = new();

  var records = new Dictionary<string, string>
  {
      ["MUG-7"] = "stock: 140, weekly sales: 45, supplier: SUP-2",
      ["MUG-9"] = "stock: 300, weekly sales: 30, supplier: SUP-2",
      ["SUP-2"] = "lead time: 4 weeks, minimum order: 200 units",
  };

  var getRecord = new Tool
  {
      Name = "get_record",
      Description = "Get a product or supplier record by ID.",
      InputSchema = new InputSchema
      {
          Properties = new Dictionary<string, JsonElement>
          {
              ["id"] = JsonSerializer.SerializeToElement(
                  new { type = "string" }),
          },
          Required = ["id"],
      },
  };

  const string SystemPrompt =
      "After each tool result, reflect on what it shows and "
      + "plan your next step before you act.";

  List<MessageParam> messages = [];

  async Task<Message> Send()
  {
      var response = await client.Messages.Create(new MessageCreateParams
      {
          Model = Model.ClaudeOpus5_6,
          MaxTokens = 16000,
          Thinking = new ThinkingConfigAdaptive
          {
              Display = Display.Summarized,
          },
          System = SystemPrompt,
          Tools = [getRecord],
          Messages = messages,
      });
      foreach (var block in response.Content)
      {
          if (block.TryPickThinking(out var thinking)
              && thinking.Thinking != "")
              Console.WriteLine($"[thinking] {thinking.Thinking}");
          else if (block.TryPickToolUse(out var toolUse))
              Console.WriteLine($"[tool_use] {toolUse.Input["id"]}");
          else if (block.TryPickText(out var text))
              Console.WriteLine($"[text] {text.Text}");
      }
      return response;
  }

  async Task Ask(string question)
  {
      Console.WriteLine($"> {question}");
      messages.Add(new UserMessageParam { Content = question });
      while (true)
      {
          var response = await Send();
          // Send the response back whole, thinking blocks included
          messages.Add(new AssistantMessageParam
          {
              Content = response.Content
                  .Select(block => new ContentBlockParam(block.Json))
                  .ToList(),
          });
          if (response.StopReason != StopReason.ToolUse) break;
          List<ContentBlockParam> results = [];
          foreach (var block in response.Content)
          {
              if (!block.TryPickToolUse(out var toolUse)) continue;
              var id = toolUse.Input["id"].ToString();
              results.Add(new ToolResultBlockParam(toolUse.ID)
              {
                  Content = records.GetValueOrDefault(id, "Not found"),
              });
          }
          messages.Add(new UserMessageParam { Content = results });
      }
  }

  await Ask("Will product MUG-7 sell out before a reorder lands?");
  ```

  ```go Go
  var client = anthropic.NewClient()

  var records = map[string]string{
  	"MUG-7": "stock: 140, weekly sales: 45, supplier: SUP-2",
  	"MUG-9": "stock: 300, weekly sales: 30, supplier: SUP-2",
  	"SUP-2": "lead time: 4 weeks, minimum order: 200 units",
  }

  var getRecord = anthropic.ToolParam{
  	Name: "get_record",
  	Description: anthropic.String(
  		"Get a product or supplier record by ID.",
  	),
  	InputSchema: anthropic.ToolInputSchemaParam{
  		Properties: map[string]any{
  			"id": map[string]any{"type": "string"},
  		},
  		Required: []string{"id"},
  	},
  }

  const systemPrompt = "After each tool result, reflect on what it shows " +
  	"and plan your next step before you act."

  var messages []anthropic.MessageParam

  func recordID(toolUse anthropic.ToolUseBlock) string {
  	var input struct {
  		ID string `json:"id"`
  	}
  	if err := json.Unmarshal(toolUse.Input, &input); err != nil {
  		log.Fatal(err)
  	}
  	return input.ID
  }

  func send() *anthropic.Message {
  	ctx := context.Background()
  	adaptive := &anthropic.ThinkingConfigAdaptiveParam{
  		Display: anthropic.ThinkingConfigAdaptiveDisplaySummarized,
  	}
  	response, err := client.Messages.New(ctx, anthropic.MessageNewParams{
  		Model:     anthropic.ModelClaudeOpus5_6,
  		MaxTokens: 16000,
  		Thinking: anthropic.ThinkingConfigParamUnion{
  			OfAdaptive: adaptive,
  		},
  		System:   []anthropic.TextBlockParam{{Text: systemPrompt}},
  		Tools:    []anthropic.ToolUnionParam{{OfTool: &getRecord}},
  		Messages: messages,
  	})
  	if err != nil {
  		log.Fatal(err)
  	}
  	for _, block := range response.Content {
  		switch block := block.AsAny().(type) {
  		case anthropic.ThinkingBlock:
  			if block.Thinking != "" {
  				fmt.Println("[thinking]", block.Thinking)
  			}
  		case anthropic.ToolUseBlock:
  			fmt.Println("[tool_use]", recordID(block))
  		case anthropic.TextBlock:
  			fmt.Println("[text]", block.Text)
  		}
  	}
  	return response
  }

  func ask(question string) {
  	fmt.Println(">", question)
  	messages = append(
  		messages,
  		anthropic.NewUserMessage(anthropic.NewTextBlock(question)),
  	)
  	for {
  		response := send()
  		// Send the response back whole, thinking blocks included
  		messages = append(messages, response.ToParam())
  		if response.StopReason != anthropic.StopReasonToolUse {
  			break
  		}
  		var results []anthropic.ContentBlockParamUnion
  		for _, block := range response.Content {
  			if toolUse, ok := block.AsAny().(anthropic.ToolUseBlock); ok {
  				record, found := records[recordID(toolUse)]
  				if !found {
  					record = "Not found"
  				}
  				results = append(results, anthropic.NewToolResultBlock(
  					toolUse.ID, record, false,
  				))
  			}
  		}
  		messages = append(messages, anthropic.NewUserMessage(results...))
  	}
  }

  func main() {
  	ask("Will product MUG-7 sell out before a reorder lands?")
  }
  ```

  ```java Java
  final AnthropicClient client = AnthropicOkHttpClient.fromEnv();

  final Map<String, String> records = Map.of(
      "MUG-7", "stock: 140, weekly sales: 45, supplier: SUP-2",
      "MUG-9", "stock: 300, weekly sales: 30, supplier: SUP-2",
      "SUP-2", "lead time: 4 weeks, minimum order: 200 units");

  final Tool getRecord = Tool.builder()
      .name("get_record")
      .description("Get a product or supplier record by ID.")
      .inputSchema(Tool.InputSchema.builder()
          .properties(
              JsonValue.from(Map.of("id", Map.of("type", "string"))))
          .required(List.of("id"))
          .build())
      .build();

  // The builder holds the messages of the conversation
  final MessageCreateParams.Builder params = MessageCreateParams.builder()
      .model(Model.CLAUDE_OPUS_5_6)
      .maxTokens(16000L)
      .thinking(ThinkingConfigAdaptive.builder()
          .display(ThinkingConfigAdaptive.Display.SUMMARIZED)
          .build())
      .system("After each tool result, reflect on what it shows and "
          + "plan your next step before you act.")
      .addTool(getRecord);

  String recordId(ToolUseBlock toolUse) {
      return String.valueOf(toolUse._input().convert(Map.class).get("id"));
  }

  Message send() {
      Message response = client.messages().create(params.build());
      for (var block : response.content()) {
          block.thinking()
              .filter(thinking -> !thinking.thinking().isEmpty())
              .ifPresent(thinking ->
                  IO.println("[thinking] " + thinking.thinking()));
          block.toolUse()
              .ifPresent(call -> IO.println("[tool_use] " + recordId(call)));
          block.text()
              .ifPresent(text -> IO.println("[text] " + text.text()));
      }
      return response;
  }

  void ask(String question) {
      IO.println("> " + question);
      params.addUserMessage(question);
      while (true) {
          Message response = send();
          // Send the response back whole, thinking blocks included
          params.addMessage(response);
          if (!StopReason.TOOL_USE.equals(
                  response.stopReason().orElse(null))) {
              break;
          }
          List<ContentBlockParam> results = new ArrayList<>();
          for (var block : response.content()) {
              block.toolUse().ifPresent(toolUse -> results.add(
                  ContentBlockParam.ofToolResult(
                      ToolResultBlockParam.builder()
                          .toolUseId(toolUse.id())
                          .content(records.getOrDefault(
                              recordId(toolUse), "Not found"))
                          .build())));
          }
          params.addUserMessageOfContentBlockParams(results);
      }
  }

  void main() {
      ask("Will product MUG-7 sell out before a reorder lands?");
  }
  ```

  ```php PHP
  $client = new Client();

  const RECORDS = [
      'MUG-7' => 'stock: 140, weekly sales: 45, supplier: SUP-2',
      'MUG-9' => 'stock: 300, weekly sales: 30, supplier: SUP-2',
      'SUP-2' => 'lead time: 4 weeks, minimum order: 200 units',
  ];

  const GET_RECORD = [
      'name' => 'get_record',
      'description' => 'Get a product or supplier record by ID.',
      'inputSchema' => [
          'type' => 'object',
          'properties' => ['id' => ['type' => 'string']],
          'required' => ['id'],
      ],
  ];

  const SYSTEM = 'After each tool result, reflect on what it shows and '
      . 'plan your next step before you act.';

  $messages = [];

  /** @param list<UserMessageParam|AssistantMessageParam> $messages */
  function send(Client $client, array $messages): Message
  {
      $response = $client->messages->create(
          model: Model::CLAUDE_OPUS_5_6,
          maxTokens: 16000,
          thinking: ['type' => 'adaptive', 'display' => 'summarized'],
          system: SYSTEM,
          tools: [GET_RECORD],
          messages: $messages,
      );
      foreach ($response->content as $block) {
          switch (true) {
              case $block instanceof \Anthropic\Messages\ThinkingBlock:
                  if ($block->thinking !== '') {
                      echo "[thinking] {$block->thinking}\n";
                  }
                  break;
              case $block instanceof \Anthropic\Messages\ToolUseBlock:
                  /** @var array{id: string} $input */
                  $input = $block->input;
                  echo "[tool_use] {$input['id']}\n";
                  break;
              case $block instanceof \Anthropic\Messages\TextBlock:
                  echo "[text] {$block->text}\n";
                  break;
          }
      }

      return $response;
  }

  /** @param list<UserMessageParam|AssistantMessageParam> $messages */
  function ask(Client $client, array &$messages, string $question): void
  {
      echo "> {$question}\n";
      $messages[] = UserMessageParam::with(content: $question);
      while (true) {
          $response = send($client, $messages);
          // Send the response back whole, thinking blocks included
          $messages[] = AssistantMessageParam::fromArray([
              'content' => $response->content,
          ]);
          if ($response->stopReason !== 'tool_use') {
              break;
          }
          $results = [];
          foreach ($response->content as $block) {
              if ($block instanceof \Anthropic\Messages\ToolUseBlock) {
                  /** @var array{id: string} $input */
                  $input = $block->input;
                  $results[] = ToolResultBlockParam::with(
                      toolUseID: $block->id,
                      content: RECORDS[$input['id']] ?? 'Not found',
                  );
              }
          }
          $messages[] = UserMessageParam::with(content: $results);
      }
  }

  ask(
      $client,
      $messages,
      'Will product MUG-7 sell out before a reorder lands?',
  );
  ```

  ```ruby Ruby
  CLIENT = Anthropic::Client.new

  RECORDS = {
    "MUG-7" => "stock: 140, weekly sales: 45, supplier: SUP-2",
    "MUG-9" => "stock: 300, weekly sales: 30, supplier: SUP-2",
    "SUP-2" => "lead time: 4 weeks, minimum order: 200 units"
  }

  GET_RECORD = {
    name: "get_record",
    description: "Get a product or supplier record by ID.",
    input_schema: {
      type: "object",
      properties: {id: {type: "string"}},
      required: ["id"]
    }
  }

  SYSTEM = "After each tool result, reflect on what it shows and " \
    "plan your next step before you act."

  def send_request(messages)
    response = CLIENT.messages.create(
      model: Anthropic::Model::CLAUDE_OPUS_5_6,
      max_tokens: 16_000,
      thinking: {type: :adaptive, display: :summarized},
      system_: SYSTEM,
      tools: [GET_RECORD],
      messages: messages
    )
    response.content.each do |block|
      case block
      when Anthropic::Models::ThinkingBlock
        puts "[thinking] #{block.thinking}" unless block.thinking.empty?
      when Anthropic::Models::ToolUseBlock
        puts "[tool_use] #{block.input[:id]}"
      when Anthropic::Models::TextBlock
        puts "[text] #{block.text}"
      end
    end
    response
  end

  def ask(messages, question)
    puts "> #{question}"
    messages << {role: "user", content: question}
    loop do
      response = send_request(messages)
      # Send the response back whole, thinking blocks included
      messages << {role: "assistant", content: response.content}
      break unless response.stop_reason == :tool_use

      calls = response.content.grep(Anthropic::Models::ToolUseBlock)
      results = calls.map do |block|
        {
          type: "tool_result",
          tool_use_id: block.id,
          content: RECORDS.fetch(block.input[:id], "Not found")
        }
      end
      messages << {role: "user", content: results}
    end
  end

  messages = []
  ask(messages, "Will product MUG-7 sell out before a reorder lands?")
  ```

  ```rust Rust
  // cargo add anthropic schemars serde \
  //   --features anthropic/schemars,serde/derive
  // ...
  #[derive(Deserialize, JsonSchema)]
  struct GetRecord {
      id: String,
  }

  const SYSTEM: &str = "After each tool result, reflect on what it shows \
      and plan your next step before you act.";

  fn get_record(id: &str) -> &'static str {
      match id {
          "MUG-7" => "stock: 140, weekly sales: 45, supplier: SUP-2",
          "MUG-9" => "stock: 300, weekly sales: 30, supplier: SUP-2",
          "SUP-2" => "lead time: 4 weeks, minimum order: 200 units",
          _ => "Not found",
      }
  }

  async fn send(client: &Client, params: &MessageCreateParams) -> anthropic::Result<Message> {
      let response = client.messages().create(params).await?;
      for block in &response.content {
          match block {
              ContentBlock::Thinking(block) if !block.thinking.is_empty() => {
                  println!("[thinking] {}", block.thinking)
              }
              ContentBlock::ToolUse(block) => {
                  let GetRecord { id } = block.parse_input()?;
                  println!("[tool_use] {id}")
              }
              ContentBlock::Text(block) => {
                  println!("[text] {}", block.text)
              }
              _ => {}
          }
      }
      Ok(response)
  }

  async fn ask(
      client: &Client,
      params: &mut MessageCreateParams,
      question: &str,
  ) -> anthropic::Result<()> {
      println!("> {question}");
      params.messages.push(MessageParam::user(question));
      loop {
          let response = send(client, params).await?;
          // Send the response back whole, thinking blocks included
          params.messages.push(response.clone().into());
          if response.stop_reason != Some(StopReason::ToolUse) {
              break;
          }
          let tool_results: Vec<_> = response
              .tool_uses()
              .map(|call| match call.parse_input::<GetRecord>() {
                  Ok(input) => call.result(get_record(&input.id)),
                  Err(error) => call.error_result(error.to_string()),
              })
              .collect();
          params.messages.push(MessageParam::user(tool_results));
      }
      Ok(())
  }

  #[tokio::main]
  async fn main() -> anthropic::Result<()> {
      let client = Client::from_env()?;

      let tool = Tool::for_type::<GetRecord>("get_record")
          .description("Get a product or supplier record by ID.");
      let thinking = ThinkingConfigAdaptive::new().display(ThinkingDisplayMode::Summarized);

      // The params hold the messages of the conversation
      let mut params = MessageCreateParams::builder()
          .model(Model::ClaudeOpus5_6)
          .max_tokens(16_000)
          .messages([])
          .thinking(thinking)
          .system(SYSTEM)
          .add_tool(tool)
          .build();

      ask(
          &client,
          &mut params,
          "Will product MUG-7 sell out before a reorder lands?",
      )
      .await?;
      Ok(())
  }
  ```
</CodeGroup>

```text Output wrap
> Will product MUG-7 sell out before a reorder lands?
[thinking] I need the stock and sales for MUG-7 first.
[text] I'll start with the product record.
[tool_use] MUG-7
[thinking] 140 units at 45 a week is about 3 weeks. I need the lead time for SUP-2.
[text] Stock covers about 3 weeks. Next, I'll check the supplier.
[tool_use] SUP-2
[thinking] The lead time is 4 weeks, so there's a gap of about 1 week.
[text] Yes. MUG-7 sells out in about 3 weeks, and a reorder takes 4.
```

The three requests are one assistant turn. Claude thinks again after each result, which is [interleaved thinking](https://platform.claude.com/docs/en/build-with-claude/thinking/interleaved). If the loop edited or rebuilt the thinking blocks, the API would return a 400 error. [Thinking with tool use](https://platform.claude.com/docs/en/build-with-claude/thinking/reference/tool-use) has the rules.

## Ask a follow-up question

The agent answers one question. Ask a second one with the same `messages`. The history already holds the earlier thinking, so nothing else changes.

<CodeGroup exclude="shell">
  ```python Python
  client = anthropic.Anthropic()

  RECORDS = {
      "MUG-7": "stock: 140, weekly sales: 45, supplier: SUP-2",
      "MUG-9": "stock: 300, weekly sales: 30, supplier: SUP-2",
      "SUP-2": "lead time: 4 weeks, minimum order: 200 units",
  }

  get_record: ToolParam = {
      "name": "get_record",
      "description": "Get a product or supplier record by ID.",
      "input_schema": {
          "type": "object",
          "properties": {"id": {"type": "string"}},
          "required": ["id"],
      },
  }

  SYSTEM = (
      "After each tool result, reflect on what it shows and "
      "plan your next step before you act."
  )

  messages: list[MessageParam] = []


  def send() -> Message:
      response = client.messages.create(
          model="claude-opus-5-6",
          max_tokens=16000,
          thinking={"type": "adaptive", "display": "summarized"},
          system=SYSTEM,
          tools=[get_record],
          messages=messages,
      )
      for block in response.content:
          match block.type:
              case "thinking" if block.thinking:
                  print(f"[thinking] {block.thinking}")
              case "tool_use":
                  print(f"[tool_use] {block.input['id']}")
              case "text":
                  print(f"[text] {block.text}")
      return response


  def ask(question: str) -> None:
      print(f"> {question}")
      messages.append({"role": "user", "content": question})
      while True:
          response = send()
          # Send the response back whole, thinking blocks included
          messages.append({"role": "assistant", "content": response.content})
          if response.stop_reason != "tool_use":
              break
          results: list[ToolResultBlockParam] = [
              {
                  "type": "tool_result",
                  "tool_use_id": block.id,
                  "content": RECORDS.get(str(block.input["id"]), "Not found"),
              }
              for block in response.content
              if block.type == "tool_use"
          ]
          messages.append({"role": "user", "content": results})


  ask("Will product MUG-7 sell out before a reorder lands?")
  ask("How about MUG-9? Can both share one order?")
  ```

  ```typescript TypeScript
  const client = new Anthropic();

  const records: Record<string, string> = {
    "MUG-7": "stock: 140, weekly sales: 45, supplier: SUP-2",
    "MUG-9": "stock: 300, weekly sales: 30, supplier: SUP-2",
    "SUP-2": "lead time: 4 weeks, minimum order: 200 units"
  };

  const getRecord: Anthropic.Tool = {
    name: "get_record",
    description: "Get a product or supplier record by ID.",
    input_schema: {
      type: "object",
      properties: { id: { type: "string" } },
      required: ["id"]
    }
  };

  const system =
    "After each tool result, reflect on what it shows and " +
    "plan your next step before you act.";

  const messages: Anthropic.MessageParam[] = [];

  async function send(): Promise<Anthropic.Message> {
    const response = await client.messages.create({
      model: "claude-opus-5-6",
      max_tokens: 16000,
      thinking: { type: "adaptive", display: "summarized" },
      system,
      tools: [getRecord],
      messages
    });
    for (const block of response.content) {
      switch (block.type) {
        case "thinking":
          if (block.thinking) {
            console.log(`[thinking] ${block.thinking}`);
          }
          break;
        case "tool_use":
          console.log(`[tool_use] ${(block.input as { id: string }).id}`);
          break;
        case "text":
          console.log(`[text] ${block.text}`);
          break;
      }
    }
    return response;
  }

  async function ask(question: string): Promise<void> {
    console.log(`> ${question}`);
    messages.push({ role: "user", content: question });
    while (true) {
      const response = await send();
      // Send the response back whole, thinking blocks included
      messages.push({ role: "assistant", content: response.content });
      if (response.stop_reason !== "tool_use") {
        break;
      }
      const results: Anthropic.ToolResultBlockParam[] = [];
      for (const block of response.content) {
        if (block.type !== "tool_use") {
          continue;
        }
        const { id } = block.input as { id: string };
        results.push({
          type: "tool_result",
          tool_use_id: block.id,
          content: records[id] ?? "Not found"
        });
      }
      messages.push({ role: "user", content: results });
    }
  }

  await ask("Will product MUG-7 sell out before a reorder lands?");
  await ask("How about MUG-9? Can both share one order?");
  ```

  ```csharp C#
  AnthropicClient client = new();

  var records = new Dictionary<string, string>
  {
      ["MUG-7"] = "stock: 140, weekly sales: 45, supplier: SUP-2",
      ["MUG-9"] = "stock: 300, weekly sales: 30, supplier: SUP-2",
      ["SUP-2"] = "lead time: 4 weeks, minimum order: 200 units",
  };

  var getRecord = new Tool
  {
      Name = "get_record",
      Description = "Get a product or supplier record by ID.",
      InputSchema = new InputSchema
      {
          Properties = new Dictionary<string, JsonElement>
          {
              ["id"] = JsonSerializer.SerializeToElement(
                  new { type = "string" }),
          },
          Required = ["id"],
      },
  };

  const string SystemPrompt =
      "After each tool result, reflect on what it shows and "
      + "plan your next step before you act.";

  List<MessageParam> messages = [];

  async Task<Message> Send()
  {
      var response = await client.Messages.Create(new MessageCreateParams
      {
          Model = Model.ClaudeOpus5_6,
          MaxTokens = 16000,
          Thinking = new ThinkingConfigAdaptive
          {
              Display = Display.Summarized,
          },
          System = SystemPrompt,
          Tools = [getRecord],
          Messages = messages,
      });
      foreach (var block in response.Content)
      {
          if (block.TryPickThinking(out var thinking)
              && thinking.Thinking != "")
              Console.WriteLine($"[thinking] {thinking.Thinking}");
          else if (block.TryPickToolUse(out var toolUse))
              Console.WriteLine($"[tool_use] {toolUse.Input["id"]}");
          else if (block.TryPickText(out var text))
              Console.WriteLine($"[text] {text.Text}");
      }
      return response;
  }

  async Task Ask(string question)
  {
      Console.WriteLine($"> {question}");
      messages.Add(new UserMessageParam { Content = question });
      while (true)
      {
          var response = await Send();
          // Send the response back whole, thinking blocks included
          messages.Add(new AssistantMessageParam
          {
              Content = response.Content
                  .Select(block => new ContentBlockParam(block.Json))
                  .ToList(),
          });
          if (response.StopReason != StopReason.ToolUse) break;
          List<ContentBlockParam> results = [];
          foreach (var block in response.Content)
          {
              if (!block.TryPickToolUse(out var toolUse)) continue;
              var id = toolUse.Input["id"].ToString();
              results.Add(new ToolResultBlockParam(toolUse.ID)
              {
                  Content = records.GetValueOrDefault(id, "Not found"),
              });
          }
          messages.Add(new UserMessageParam { Content = results });
      }
  }

  await Ask("Will product MUG-7 sell out before a reorder lands?");
  await Ask("How about MUG-9? Can both share one order?");
  ```

  ```go Go
  var client = anthropic.NewClient()

  var records = map[string]string{
  	"MUG-7": "stock: 140, weekly sales: 45, supplier: SUP-2",
  	"MUG-9": "stock: 300, weekly sales: 30, supplier: SUP-2",
  	"SUP-2": "lead time: 4 weeks, minimum order: 200 units",
  }

  var getRecord = anthropic.ToolParam{
  	Name: "get_record",
  	Description: anthropic.String(
  		"Get a product or supplier record by ID.",
  	),
  	InputSchema: anthropic.ToolInputSchemaParam{
  		Properties: map[string]any{
  			"id": map[string]any{"type": "string"},
  		},
  		Required: []string{"id"},
  	},
  }

  const systemPrompt = "After each tool result, reflect on what it shows " +
  	"and plan your next step before you act."

  var messages []anthropic.MessageParam

  func recordID(toolUse anthropic.ToolUseBlock) string {
  	var input struct {
  		ID string `json:"id"`
  	}
  	if err := json.Unmarshal(toolUse.Input, &input); err != nil {
  		log.Fatal(err)
  	}
  	return input.ID
  }

  func send() *anthropic.Message {
  	ctx := context.Background()
  	adaptive := &anthropic.ThinkingConfigAdaptiveParam{
  		Display: anthropic.ThinkingConfigAdaptiveDisplaySummarized,
  	}
  	response, err := client.Messages.New(ctx, anthropic.MessageNewParams{
  		Model:     anthropic.ModelClaudeOpus5_6,
  		MaxTokens: 16000,
  		Thinking: anthropic.ThinkingConfigParamUnion{
  			OfAdaptive: adaptive,
  		},
  		System:   []anthropic.TextBlockParam{{Text: systemPrompt}},
  		Tools:    []anthropic.ToolUnionParam{{OfTool: &getRecord}},
  		Messages: messages,
  	})
  	if err != nil {
  		log.Fatal(err)
  	}
  	for _, block := range response.Content {
  		switch block := block.AsAny().(type) {
  		case anthropic.ThinkingBlock:
  			if block.Thinking != "" {
  				fmt.Println("[thinking]", block.Thinking)
  			}
  		case anthropic.ToolUseBlock:
  			fmt.Println("[tool_use]", recordID(block))
  		case anthropic.TextBlock:
  			fmt.Println("[text]", block.Text)
  		}
  	}
  	return response
  }

  func ask(question string) {
  	fmt.Println(">", question)
  	messages = append(
  		messages,
  		anthropic.NewUserMessage(anthropic.NewTextBlock(question)),
  	)
  	for {
  		response := send()
  		// Send the response back whole, thinking blocks included
  		messages = append(messages, response.ToParam())
  		if response.StopReason != anthropic.StopReasonToolUse {
  			break
  		}
  		var results []anthropic.ContentBlockParamUnion
  		for _, block := range response.Content {
  			if toolUse, ok := block.AsAny().(anthropic.ToolUseBlock); ok {
  				record, found := records[recordID(toolUse)]
  				if !found {
  					record = "Not found"
  				}
  				results = append(results, anthropic.NewToolResultBlock(
  					toolUse.ID, record, false,
  				))
  			}
  		}
  		messages = append(messages, anthropic.NewUserMessage(results...))
  	}
  }

  func main() {
  	ask("Will product MUG-7 sell out before a reorder lands?")
  	ask("How about MUG-9? Can both share one order?")
  }
  ```

  ```java Java
  final AnthropicClient client = AnthropicOkHttpClient.fromEnv();

  final Map<String, String> records = Map.of(
      "MUG-7", "stock: 140, weekly sales: 45, supplier: SUP-2",
      "MUG-9", "stock: 300, weekly sales: 30, supplier: SUP-2",
      "SUP-2", "lead time: 4 weeks, minimum order: 200 units");

  final Tool getRecord = Tool.builder()
      .name("get_record")
      .description("Get a product or supplier record by ID.")
      .inputSchema(Tool.InputSchema.builder()
          .properties(
              JsonValue.from(Map.of("id", Map.of("type", "string"))))
          .required(List.of("id"))
          .build())
      .build();

  // The builder holds the messages of the conversation
  final MessageCreateParams.Builder params = MessageCreateParams.builder()
      .model(Model.CLAUDE_OPUS_5_6)
      .maxTokens(16000L)
      .thinking(ThinkingConfigAdaptive.builder()
          .display(ThinkingConfigAdaptive.Display.SUMMARIZED)
          .build())
      .system("After each tool result, reflect on what it shows and "
          + "plan your next step before you act.")
      .addTool(getRecord);

  String recordId(ToolUseBlock toolUse) {
      return String.valueOf(toolUse._input().convert(Map.class).get("id"));
  }

  Message send() {
      Message response = client.messages().create(params.build());
      for (var block : response.content()) {
          block.thinking()
              .filter(thinking -> !thinking.thinking().isEmpty())
              .ifPresent(thinking ->
                  IO.println("[thinking] " + thinking.thinking()));
          block.toolUse()
              .ifPresent(call -> IO.println("[tool_use] " + recordId(call)));
          block.text()
              .ifPresent(text -> IO.println("[text] " + text.text()));
      }
      return response;
  }

  void ask(String question) {
      IO.println("> " + question);
      params.addUserMessage(question);
      while (true) {
          Message response = send();
          // Send the response back whole, thinking blocks included
          params.addMessage(response);
          if (!StopReason.TOOL_USE.equals(
                  response.stopReason().orElse(null))) {
              break;
          }
          List<ContentBlockParam> results = new ArrayList<>();
          for (var block : response.content()) {
              block.toolUse().ifPresent(toolUse -> results.add(
                  ContentBlockParam.ofToolResult(
                      ToolResultBlockParam.builder()
                          .toolUseId(toolUse.id())
                          .content(records.getOrDefault(
                              recordId(toolUse), "Not found"))
                          .build())));
          }
          params.addUserMessageOfContentBlockParams(results);
      }
  }

  void main() {
      ask("Will product MUG-7 sell out before a reorder lands?");
      ask("How about MUG-9? Can both share one order?");
  }
  ```

  ```php PHP
  $client = new Client();

  const RECORDS = [
      'MUG-7' => 'stock: 140, weekly sales: 45, supplier: SUP-2',
      'MUG-9' => 'stock: 300, weekly sales: 30, supplier: SUP-2',
      'SUP-2' => 'lead time: 4 weeks, minimum order: 200 units',
  ];

  const GET_RECORD = [
      'name' => 'get_record',
      'description' => 'Get a product or supplier record by ID.',
      'inputSchema' => [
          'type' => 'object',
          'properties' => ['id' => ['type' => 'string']],
          'required' => ['id'],
      ],
  ];

  const SYSTEM = 'After each tool result, reflect on what it shows and '
      . 'plan your next step before you act.';

  $messages = [];

  /** @param list<UserMessageParam|AssistantMessageParam> $messages */
  function send(Client $client, array $messages): Message
  {
      $response = $client->messages->create(
          model: Model::CLAUDE_OPUS_5_6,
          maxTokens: 16000,
          thinking: ['type' => 'adaptive', 'display' => 'summarized'],
          system: SYSTEM,
          tools: [GET_RECORD],
          messages: $messages,
      );
      foreach ($response->content as $block) {
          switch (true) {
              case $block instanceof \Anthropic\Messages\ThinkingBlock:
                  if ($block->thinking !== '') {
                      echo "[thinking] {$block->thinking}\n";
                  }
                  break;
              case $block instanceof \Anthropic\Messages\ToolUseBlock:
                  /** @var array{id: string} $input */
                  $input = $block->input;
                  echo "[tool_use] {$input['id']}\n";
                  break;
              case $block instanceof \Anthropic\Messages\TextBlock:
                  echo "[text] {$block->text}\n";
                  break;
          }
      }

      return $response;
  }

  /** @param list<UserMessageParam|AssistantMessageParam> $messages */
  function ask(Client $client, array &$messages, string $question): void
  {
      echo "> {$question}\n";
      $messages[] = UserMessageParam::with(content: $question);
      while (true) {
          $response = send($client, $messages);
          // Send the response back whole, thinking blocks included
          $messages[] = AssistantMessageParam::fromArray([
              'content' => $response->content,
          ]);
          if ($response->stopReason !== 'tool_use') {
              break;
          }
          $results = [];
          foreach ($response->content as $block) {
              if ($block instanceof \Anthropic\Messages\ToolUseBlock) {
                  /** @var array{id: string} $input */
                  $input = $block->input;
                  $results[] = ToolResultBlockParam::with(
                      toolUseID: $block->id,
                      content: RECORDS[$input['id']] ?? 'Not found',
                  );
              }
          }
          $messages[] = UserMessageParam::with(content: $results);
      }
  }

  ask(
      $client,
      $messages,
      'Will product MUG-7 sell out before a reorder lands?',
  );
  ask($client, $messages, 'How about MUG-9? Can both share one order?');
  ```

  ```ruby Ruby
  CLIENT = Anthropic::Client.new

  RECORDS = {
    "MUG-7" => "stock: 140, weekly sales: 45, supplier: SUP-2",
    "MUG-9" => "stock: 300, weekly sales: 30, supplier: SUP-2",
    "SUP-2" => "lead time: 4 weeks, minimum order: 200 units"
  }

  GET_RECORD = {
    name: "get_record",
    description: "Get a product or supplier record by ID.",
    input_schema: {
      type: "object",
      properties: {id: {type: "string"}},
      required: ["id"]
    }
  }

  SYSTEM = "After each tool result, reflect on what it shows and " \
    "plan your next step before you act."

  def send_request(messages)
    response = CLIENT.messages.create(
      model: Anthropic::Model::CLAUDE_OPUS_5_6,
      max_tokens: 16_000,
      thinking: {type: :adaptive, display: :summarized},
      system_: SYSTEM,
      tools: [GET_RECORD],
      messages: messages
    )
    response.content.each do |block|
      case block
      when Anthropic::Models::ThinkingBlock
        puts "[thinking] #{block.thinking}" unless block.thinking.empty?
      when Anthropic::Models::ToolUseBlock
        puts "[tool_use] #{block.input[:id]}"
      when Anthropic::Models::TextBlock
        puts "[text] #{block.text}"
      end
    end
    response
  end

  def ask(messages, question)
    puts "> #{question}"
    messages << {role: "user", content: question}
    loop do
      response = send_request(messages)
      # Send the response back whole, thinking blocks included
      messages << {role: "assistant", content: response.content}
      break unless response.stop_reason == :tool_use

      calls = response.content.grep(Anthropic::Models::ToolUseBlock)
      results = calls.map do |block|
        {
          type: "tool_result",
          tool_use_id: block.id,
          content: RECORDS.fetch(block.input[:id], "Not found")
        }
      end
      messages << {role: "user", content: results}
    end
  end

  messages = []
  ask(messages, "Will product MUG-7 sell out before a reorder lands?")
  ask(messages, "How about MUG-9? Can both share one order?")
  ```

  ```rust Rust
  // cargo add anthropic schemars serde \
  //   --features anthropic/schemars,serde/derive
  // ...
  #[derive(Deserialize, JsonSchema)]
  struct GetRecord {
      id: String,
  }

  const SYSTEM: &str = "After each tool result, reflect on what it shows \
      and plan your next step before you act.";

  fn get_record(id: &str) -> &'static str {
      match id {
          "MUG-7" => "stock: 140, weekly sales: 45, supplier: SUP-2",
          "MUG-9" => "stock: 300, weekly sales: 30, supplier: SUP-2",
          "SUP-2" => "lead time: 4 weeks, minimum order: 200 units",
          _ => "Not found",
      }
  }

  async fn send(client: &Client, params: &MessageCreateParams) -> anthropic::Result<Message> {
      let response = client.messages().create(params).await?;
      for block in &response.content {
          match block {
              ContentBlock::Thinking(block) if !block.thinking.is_empty() => {
                  println!("[thinking] {}", block.thinking)
              }
              ContentBlock::ToolUse(block) => {
                  let GetRecord { id } = block.parse_input()?;
                  println!("[tool_use] {id}")
              }
              ContentBlock::Text(block) => {
                  println!("[text] {}", block.text)
              }
              _ => {}
          }
      }
      Ok(response)
  }

  async fn ask(
      client: &Client,
      params: &mut MessageCreateParams,
      question: &str,
  ) -> anthropic::Result<()> {
      println!("> {question}");
      params.messages.push(MessageParam::user(question));
      loop {
          let response = send(client, params).await?;
          // Send the response back whole, thinking blocks included
          params.messages.push(response.clone().into());
          if response.stop_reason != Some(StopReason::ToolUse) {
              break;
          }
          let tool_results: Vec<_> = response
              .tool_uses()
              .map(|call| match call.parse_input::<GetRecord>() {
                  Ok(input) => call.result(get_record(&input.id)),
                  Err(error) => call.error_result(error.to_string()),
              })
              .collect();
          params.messages.push(MessageParam::user(tool_results));
      }
      Ok(())
  }

  #[tokio::main]
  async fn main() -> anthropic::Result<()> {
      let client = Client::from_env()?;

      let tool = Tool::for_type::<GetRecord>("get_record")
          .description("Get a product or supplier record by ID.");
      let thinking = ThinkingConfigAdaptive::new().display(ThinkingDisplayMode::Summarized);

      // The params hold the messages of the conversation
      let mut params = MessageCreateParams::builder()
          .model(Model::ClaudeOpus5_6)
          .max_tokens(16_000)
          .messages([])
          .thinking(thinking)
          .system(SYSTEM)
          .add_tool(tool)
          .build();

      ask(
          &client,
          &mut params,
          "Will product MUG-7 sell out before a reorder lands?",
      )
      .await?;
      ask(
          &client,
          &mut params,
          "How about MUG-9? Can both share one order?",
      )
      .await?;
      Ok(())
  }
  ```
</CodeGroup>

```text Output wrap
> Will product MUG-7 sell out before a reorder lands?
...
> How about MUG-9? Can both share one order?
[tool_use] MUG-9
[thinking] 300 units at 30 a week is 10 weeks. Both come from SUP-2, with a 200-unit minimum.
[text] MUG-9 has about 10 weeks of stock. Both come from SUP-2, so they can share an order.
```

Claude doesn’t look up the supplier again, because that result is in the history. The first response of this turn has no thinking block, and the loop handles that with no special case. Keep adding to the history and don’t edit it, because [preserved thinking](https://platform.claude.com/docs/en/build-with-claude/preserved-thinking) ties each block to what came before it.

## Measure the thinking in each turn

The summaries don’t show what the thinking cost. Add up the output tokens and thinking tokens across the requests of each turn.

<CodeGroup exclude="shell">
  ```python Python
  client = anthropic.Anthropic()

  RECORDS = {
      "MUG-7": "stock: 140, weekly sales: 45, supplier: SUP-2",
      "MUG-9": "stock: 300, weekly sales: 30, supplier: SUP-2",
      "SUP-2": "lead time: 4 weeks, minimum order: 200 units",
  }

  get_record: ToolParam = {
      "name": "get_record",
      "description": "Get a product or supplier record by ID.",
      "input_schema": {
          "type": "object",
          "properties": {"id": {"type": "string"}},
          "required": ["id"],
      },
  }

  SYSTEM = (
      "After each tool result, reflect on what it shows and "
      "plan your next step before you act."
  )

  messages: list[MessageParam] = []


  def send() -> Message:
      response = client.messages.create(
          model="claude-opus-5-6",
          max_tokens=16000,
          thinking={"type": "adaptive", "display": "summarized"},
          system=SYSTEM,
          tools=[get_record],
          messages=messages,
      )
      for block in response.content:
          match block.type:
              case "thinking" if block.thinking:
                  print(f"[thinking] {block.thinking}")
              case "tool_use":
                  print(f"[tool_use] {block.input['id']}")
              case "text":
                  print(f"[text] {block.text}")
      return response


  def ask(question: str) -> None:
      print(f"> {question}")
      messages.append({"role": "user", "content": question})
      output = thinking = 0
      while True:
          response = send()
          output += response.usage.output_tokens
          if details := response.usage.output_tokens_details:
              thinking += details.thinking_tokens
          # Send the response back whole, thinking blocks included
          messages.append({"role": "assistant", "content": response.content})
          if response.stop_reason != "tool_use":
              break
          results: list[ToolResultBlockParam] = [
              {
                  "type": "tool_result",
                  "tool_use_id": block.id,
                  "content": RECORDS.get(str(block.input["id"]), "Not found"),
              }
              for block in response.content
              if block.type == "tool_use"
          ]
          messages.append({"role": "user", "content": results})
      print(f"Turn: {output} output tokens, {thinking} for thinking")


  ask("Will product MUG-7 sell out before a reorder lands?")
  ask("How about MUG-9? Can both share one order?")
  ```

  ```typescript TypeScript
  const client = new Anthropic();

  const records: Record<string, string> = {
    "MUG-7": "stock: 140, weekly sales: 45, supplier: SUP-2",
    "MUG-9": "stock: 300, weekly sales: 30, supplier: SUP-2",
    "SUP-2": "lead time: 4 weeks, minimum order: 200 units"
  };

  const getRecord: Anthropic.Tool = {
    name: "get_record",
    description: "Get a product or supplier record by ID.",
    input_schema: {
      type: "object",
      properties: { id: { type: "string" } },
      required: ["id"]
    }
  };

  const system =
    "After each tool result, reflect on what it shows and " +
    "plan your next step before you act.";

  const messages: Anthropic.MessageParam[] = [];

  async function send(): Promise<Anthropic.Message> {
    const response = await client.messages.create({
      model: "claude-opus-5-6",
      max_tokens: 16000,
      thinking: { type: "adaptive", display: "summarized" },
      system,
      tools: [getRecord],
      messages
    });
    for (const block of response.content) {
      switch (block.type) {
        case "thinking":
          if (block.thinking) {
            console.log(`[thinking] ${block.thinking}`);
          }
          break;
        case "tool_use":
          console.log(`[tool_use] ${(block.input as { id: string }).id}`);
          break;
        case "text":
          console.log(`[text] ${block.text}`);
          break;
      }
    }
    return response;
  }

  async function ask(question: string): Promise<void> {
    console.log(`> ${question}`);
    messages.push({ role: "user", content: question });
    let output = 0;
    let thinking = 0;
    while (true) {
      const response = await send();
      output += response.usage.output_tokens;
      thinking += response.usage.output_tokens_details?.thinking_tokens ?? 0;
      // Send the response back whole, thinking blocks included
      messages.push({ role: "assistant", content: response.content });
      if (response.stop_reason !== "tool_use") {
        break;
      }
      const results: Anthropic.ToolResultBlockParam[] = [];
      for (const block of response.content) {
        if (block.type !== "tool_use") {
          continue;
        }
        const { id } = block.input as { id: string };
        results.push({
          type: "tool_result",
          tool_use_id: block.id,
          content: records[id] ?? "Not found"
        });
      }
      messages.push({ role: "user", content: results });
    }
    console.log(`Turn: ${output} output tokens, ${thinking} for thinking`);
  }

  await ask("Will product MUG-7 sell out before a reorder lands?");
  await ask("How about MUG-9? Can both share one order?");
  ```

  ```csharp C#
  AnthropicClient client = new();

  var records = new Dictionary<string, string>
  {
      ["MUG-7"] = "stock: 140, weekly sales: 45, supplier: SUP-2",
      ["MUG-9"] = "stock: 300, weekly sales: 30, supplier: SUP-2",
      ["SUP-2"] = "lead time: 4 weeks, minimum order: 200 units",
  };

  var getRecord = new Tool
  {
      Name = "get_record",
      Description = "Get a product or supplier record by ID.",
      InputSchema = new InputSchema
      {
          Properties = new Dictionary<string, JsonElement>
          {
              ["id"] = JsonSerializer.SerializeToElement(
                  new { type = "string" }),
          },
          Required = ["id"],
      },
  };

  const string SystemPrompt =
      "After each tool result, reflect on what it shows and "
      + "plan your next step before you act.";

  List<MessageParam> messages = [];

  async Task<Message> Send()
  {
      var response = await client.Messages.Create(new MessageCreateParams
      {
          Model = Model.ClaudeOpus5_6,
          MaxTokens = 16000,
          Thinking = new ThinkingConfigAdaptive
          {
              Display = Display.Summarized,
          },
          System = SystemPrompt,
          Tools = [getRecord],
          Messages = messages,
      });
      foreach (var block in response.Content)
      {
          if (block.TryPickThinking(out var thinking)
              && thinking.Thinking != "")
              Console.WriteLine($"[thinking] {thinking.Thinking}");
          else if (block.TryPickToolUse(out var toolUse))
              Console.WriteLine($"[tool_use] {toolUse.Input["id"]}");
          else if (block.TryPickText(out var text))
              Console.WriteLine($"[text] {text.Text}");
      }
      return response;
  }

  async Task Ask(string question)
  {
      Console.WriteLine($"> {question}");
      messages.Add(new UserMessageParam { Content = question });
      long output = 0, thinking = 0;
      while (true)
      {
          var response = await Send();
          output += response.Usage.OutputTokens;
          thinking +=
              response.Usage.OutputTokensDetails?.ThinkingTokens ?? 0;
          // Send the response back whole, thinking blocks included
          messages.Add(new AssistantMessageParam
          {
              Content = response.Content
                  .Select(block => new ContentBlockParam(block.Json))
                  .ToList(),
          });
          if (response.StopReason != StopReason.ToolUse) break;
          List<ContentBlockParam> results = [];
          foreach (var block in response.Content)
          {
              if (!block.TryPickToolUse(out var toolUse)) continue;
              var id = toolUse.Input["id"].ToString();
              results.Add(new ToolResultBlockParam(toolUse.ID)
              {
                  Content = records.GetValueOrDefault(id, "Not found"),
              });
          }
          messages.Add(new UserMessageParam { Content = results });
      }
      Console.WriteLine(
          $"Turn: {output} output tokens, {thinking} for thinking");
  }

  await Ask("Will product MUG-7 sell out before a reorder lands?");
  await Ask("How about MUG-9? Can both share one order?");
  ```

  ```go Go
  var client = anthropic.NewClient()

  var records = map[string]string{
  	"MUG-7": "stock: 140, weekly sales: 45, supplier: SUP-2",
  	"MUG-9": "stock: 300, weekly sales: 30, supplier: SUP-2",
  	"SUP-2": "lead time: 4 weeks, minimum order: 200 units",
  }

  var getRecord = anthropic.ToolParam{
  	Name: "get_record",
  	Description: anthropic.String(
  		"Get a product or supplier record by ID.",
  	),
  	InputSchema: anthropic.ToolInputSchemaParam{
  		Properties: map[string]any{
  			"id": map[string]any{"type": "string"},
  		},
  		Required: []string{"id"},
  	},
  }

  const systemPrompt = "After each tool result, reflect on what it shows " +
  	"and plan your next step before you act."

  var messages []anthropic.MessageParam

  func recordID(toolUse anthropic.ToolUseBlock) string {
  	var input struct {
  		ID string `json:"id"`
  	}
  	if err := json.Unmarshal(toolUse.Input, &input); err != nil {
  		log.Fatal(err)
  	}
  	return input.ID
  }

  func send() *anthropic.Message {
  	ctx := context.Background()
  	adaptive := &anthropic.ThinkingConfigAdaptiveParam{
  		Display: anthropic.ThinkingConfigAdaptiveDisplaySummarized,
  	}
  	response, err := client.Messages.New(ctx, anthropic.MessageNewParams{
  		Model:     anthropic.ModelClaudeOpus5_6,
  		MaxTokens: 16000,
  		Thinking: anthropic.ThinkingConfigParamUnion{
  			OfAdaptive: adaptive,
  		},
  		System:   []anthropic.TextBlockParam{{Text: systemPrompt}},
  		Tools:    []anthropic.ToolUnionParam{{OfTool: &getRecord}},
  		Messages: messages,
  	})
  	if err != nil {
  		log.Fatal(err)
  	}
  	for _, block := range response.Content {
  		switch block := block.AsAny().(type) {
  		case anthropic.ThinkingBlock:
  			if block.Thinking != "" {
  				fmt.Println("[thinking]", block.Thinking)
  			}
  		case anthropic.ToolUseBlock:
  			fmt.Println("[tool_use]", recordID(block))
  		case anthropic.TextBlock:
  			fmt.Println("[text]", block.Text)
  		}
  	}
  	return response
  }

  func ask(question string) {
  	fmt.Println(">", question)
  	messages = append(
  		messages,
  		anthropic.NewUserMessage(anthropic.NewTextBlock(question)),
  	)
  	var output, thinking int64
  	for {
  		response := send()
  		output += response.Usage.OutputTokens
  		thinking += response.Usage.OutputTokensDetails.ThinkingTokens
  		// Send the response back whole, thinking blocks included
  		messages = append(messages, response.ToParam())
  		if response.StopReason != anthropic.StopReasonToolUse {
  			break
  		}
  		var results []anthropic.ContentBlockParamUnion
  		for _, block := range response.Content {
  			if toolUse, ok := block.AsAny().(anthropic.ToolUseBlock); ok {
  				record, found := records[recordID(toolUse)]
  				if !found {
  					record = "Not found"
  				}
  				results = append(results, anthropic.NewToolResultBlock(
  					toolUse.ID, record, false,
  				))
  			}
  		}
  		messages = append(messages, anthropic.NewUserMessage(results...))
  	}
  	fmt.Printf(
  		"Turn: %d output tokens, %d for thinking\n", output, thinking,
  	)
  }

  func main() {
  	ask("Will product MUG-7 sell out before a reorder lands?")
  	ask("How about MUG-9? Can both share one order?")
  }
  ```

  ```java Java
  final AnthropicClient client = AnthropicOkHttpClient.fromEnv();

  final Map<String, String> records = Map.of(
      "MUG-7", "stock: 140, weekly sales: 45, supplier: SUP-2",
      "MUG-9", "stock: 300, weekly sales: 30, supplier: SUP-2",
      "SUP-2", "lead time: 4 weeks, minimum order: 200 units");

  final Tool getRecord = Tool.builder()
      .name("get_record")
      .description("Get a product or supplier record by ID.")
      .inputSchema(Tool.InputSchema.builder()
          .properties(
              JsonValue.from(Map.of("id", Map.of("type", "string"))))
          .required(List.of("id"))
          .build())
      .build();

  // The builder holds the messages of the conversation
  final MessageCreateParams.Builder params = MessageCreateParams.builder()
      .model(Model.CLAUDE_OPUS_5_6)
      .maxTokens(16000L)
      .thinking(ThinkingConfigAdaptive.builder()
          .display(ThinkingConfigAdaptive.Display.SUMMARIZED)
          .build())
      .system("After each tool result, reflect on what it shows and "
          + "plan your next step before you act.")
      .addTool(getRecord);

  String recordId(ToolUseBlock toolUse) {
      return String.valueOf(toolUse._input().convert(Map.class).get("id"));
  }

  Message send() {
      Message response = client.messages().create(params.build());
      for (var block : response.content()) {
          block.thinking()
              .filter(thinking -> !thinking.thinking().isEmpty())
              .ifPresent(thinking ->
                  IO.println("[thinking] " + thinking.thinking()));
          block.toolUse()
              .ifPresent(call -> IO.println("[tool_use] " + recordId(call)));
          block.text()
              .ifPresent(text -> IO.println("[text] " + text.text()));
      }
      return response;
  }

  void ask(String question) {
      IO.println("> " + question);
      params.addUserMessage(question);
      long output = 0, thinking = 0;
      while (true) {
          Message response = send();
          output += response.usage().outputTokens();
          thinking += response.usage().outputTokensDetails()
              .map(details -> details.thinkingTokens())
              .orElse(0L);
          // Send the response back whole, thinking blocks included
          params.addMessage(response);
          if (!StopReason.TOOL_USE.equals(
                  response.stopReason().orElse(null))) {
              break;
          }
          List<ContentBlockParam> results = new ArrayList<>();
          for (var block : response.content()) {
              block.toolUse().ifPresent(toolUse -> results.add(
                  ContentBlockParam.ofToolResult(
                      ToolResultBlockParam.builder()
                          .toolUseId(toolUse.id())
                          .content(records.getOrDefault(
                              recordId(toolUse), "Not found"))
                          .build())));
          }
          params.addUserMessageOfContentBlockParams(results);
      }
      IO.println("Turn: " + output + " output tokens, "
          + thinking + " for thinking");
  }

  void main() {
      ask("Will product MUG-7 sell out before a reorder lands?");
      ask("How about MUG-9? Can both share one order?");
  }
  ```

  ```php PHP
  $client = new Client();

  const RECORDS = [
      'MUG-7' => 'stock: 140, weekly sales: 45, supplier: SUP-2',
      'MUG-9' => 'stock: 300, weekly sales: 30, supplier: SUP-2',
      'SUP-2' => 'lead time: 4 weeks, minimum order: 200 units',
  ];

  const GET_RECORD = [
      'name' => 'get_record',
      'description' => 'Get a product or supplier record by ID.',
      'inputSchema' => [
          'type' => 'object',
          'properties' => ['id' => ['type' => 'string']],
          'required' => ['id'],
      ],
  ];

  const SYSTEM = 'After each tool result, reflect on what it shows and '
      . 'plan your next step before you act.';

  $messages = [];

  /** @param list<UserMessageParam|AssistantMessageParam> $messages */
  function send(Client $client, array $messages): Message
  {
      $response = $client->messages->create(
          model: Model::CLAUDE_OPUS_5_6,
          maxTokens: 16000,
          thinking: ['type' => 'adaptive', 'display' => 'summarized'],
          system: SYSTEM,
          tools: [GET_RECORD],
          messages: $messages,
      );
      foreach ($response->content as $block) {
          switch (true) {
              case $block instanceof \Anthropic\Messages\ThinkingBlock:
                  if ($block->thinking !== '') {
                      echo "[thinking] {$block->thinking}\n";
                  }
                  break;
              case $block instanceof \Anthropic\Messages\ToolUseBlock:
                  /** @var array{id: string} $input */
                  $input = $block->input;
                  echo "[tool_use] {$input['id']}\n";
                  break;
              case $block instanceof \Anthropic\Messages\TextBlock:
                  echo "[text] {$block->text}\n";
                  break;
          }
      }

      return $response;
  }

  /** @param list<UserMessageParam|AssistantMessageParam> $messages */
  function ask(Client $client, array &$messages, string $question): void
  {
      echo "> {$question}\n";
      $messages[] = UserMessageParam::with(content: $question);
      $output = $thinking = 0;
      while (true) {
          $response = send($client, $messages);
          $output += $response->usage->outputTokens;
          $details = $response->usage->outputTokensDetails;
          $thinking += $details === null ? 0 : $details->thinkingTokens;
          // Send the response back whole, thinking blocks included
          $messages[] = AssistantMessageParam::fromArray([
              'content' => $response->content,
          ]);
          if ($response->stopReason !== 'tool_use') {
              break;
          }
          $results = [];
          foreach ($response->content as $block) {
              if ($block instanceof \Anthropic\Messages\ToolUseBlock) {
                  /** @var array{id: string} $input */
                  $input = $block->input;
                  $results[] = ToolResultBlockParam::with(
                      toolUseID: $block->id,
                      content: RECORDS[$input['id']] ?? 'Not found',
                  );
              }
          }
          $messages[] = UserMessageParam::with(content: $results);
      }
      echo "Turn: {$output} output tokens, {$thinking} for thinking\n";
  }

  ask(
      $client,
      $messages,
      'Will product MUG-7 sell out before a reorder lands?',
  );
  ask($client, $messages, 'How about MUG-9? Can both share one order?');
  ```

  ```ruby Ruby
  CLIENT = Anthropic::Client.new

  RECORDS = {
    "MUG-7" => "stock: 140, weekly sales: 45, supplier: SUP-2",
    "MUG-9" => "stock: 300, weekly sales: 30, supplier: SUP-2",
    "SUP-2" => "lead time: 4 weeks, minimum order: 200 units"
  }

  GET_RECORD = {
    name: "get_record",
    description: "Get a product or supplier record by ID.",
    input_schema: {
      type: "object",
      properties: {id: {type: "string"}},
      required: ["id"]
    }
  }

  SYSTEM = "After each tool result, reflect on what it shows and " \
    "plan your next step before you act."

  def send_request(messages)
    response = CLIENT.messages.create(
      model: Anthropic::Model::CLAUDE_OPUS_5_6,
      max_tokens: 16_000,
      thinking: {type: :adaptive, display: :summarized},
      system_: SYSTEM,
      tools: [GET_RECORD],
      messages: messages
    )
    response.content.each do |block|
      case block
      when Anthropic::Models::ThinkingBlock
        puts "[thinking] #{block.thinking}" unless block.thinking.empty?
      when Anthropic::Models::ToolUseBlock
        puts "[tool_use] #{block.input[:id]}"
      when Anthropic::Models::TextBlock
        puts "[text] #{block.text}"
      end
    end
    response
  end

  def ask(messages, question)
    puts "> #{question}"
    messages << {role: "user", content: question}
    output = thinking = 0
    loop do
      response = send_request(messages)
      output += response.usage.output_tokens
      thinking += response.usage.output_tokens_details&.thinking_tokens || 0
      # Send the response back whole, thinking blocks included
      messages << {role: "assistant", content: response.content}
      break unless response.stop_reason == :tool_use

      calls = response.content.grep(Anthropic::Models::ToolUseBlock)
      results = calls.map do |block|
        {
          type: "tool_result",
          tool_use_id: block.id,
          content: RECORDS.fetch(block.input[:id], "Not found")
        }
      end
      messages << {role: "user", content: results}
    end
    puts "Turn: #{output} output tokens, #{thinking} for thinking"
  end

  messages = []
  ask(messages, "Will product MUG-7 sell out before a reorder lands?")
  ask(messages, "How about MUG-9? Can both share one order?")
  ```

  ```rust Rust
  // cargo add anthropic schemars serde \
  //   --features anthropic/schemars,serde/derive
  // ...
  #[derive(Deserialize, JsonSchema)]
  struct GetRecord {
      id: String,
  }

  const SYSTEM: &str = "After each tool result, reflect on what it shows \
      and plan your next step before you act.";

  fn get_record(id: &str) -> &'static str {
      match id {
          "MUG-7" => "stock: 140, weekly sales: 45, supplier: SUP-2",
          "MUG-9" => "stock: 300, weekly sales: 30, supplier: SUP-2",
          "SUP-2" => "lead time: 4 weeks, minimum order: 200 units",
          _ => "Not found",
      }
  }

  async fn send(client: &Client, params: &MessageCreateParams) -> anthropic::Result<Message> {
      let response = client.messages().create(params).await?;
      for block in &response.content {
          match block {
              ContentBlock::Thinking(block) if !block.thinking.is_empty() => {
                  println!("[thinking] {}", block.thinking)
              }
              ContentBlock::ToolUse(block) => {
                  let GetRecord { id } = block.parse_input()?;
                  println!("[tool_use] {id}")
              }
              ContentBlock::Text(block) => {
                  println!("[text] {}", block.text)
              }
              _ => {}
          }
      }
      Ok(response)
  }

  async fn ask(
      client: &Client,
      params: &mut MessageCreateParams,
      question: &str,
  ) -> anthropic::Result<()> {
      println!("> {question}");
      params.messages.push(MessageParam::user(question));
      let (mut output, mut thinking) = (0, 0);
      loop {
          let response = send(client, params).await?;
          output += response.usage.output_tokens;
          if let Some(details) = &response.usage.output_tokens_details {
              thinking += details.thinking_tokens;
          }
          // Send the response back whole, thinking blocks included
          params.messages.push(response.clone().into());
          if response.stop_reason != Some(StopReason::ToolUse) {
              break;
          }
          let tool_results: Vec<_> = response
              .tool_uses()
              .map(|call| match call.parse_input::<GetRecord>() {
                  Ok(input) => call.result(get_record(&input.id)),
                  Err(error) => call.error_result(error.to_string()),
              })
              .collect();
          params.messages.push(MessageParam::user(tool_results));
      }
      println!("Turn: {output} output tokens, {thinking} for thinking");
      Ok(())
  }

  #[tokio::main]
  async fn main() -> anthropic::Result<()> {
      let client = Client::from_env()?;

      let tool = Tool::for_type::<GetRecord>("get_record")
          .description("Get a product or supplier record by ID.");
      let thinking = ThinkingConfigAdaptive::new().display(ThinkingDisplayMode::Summarized);

      // The params hold the messages of the conversation
      let mut params = MessageCreateParams::builder()
          .model(Model::ClaudeOpus5_6)
          .max_tokens(16_000)
          .messages([])
          .thinking(thinking)
          .system(SYSTEM)
          .add_tool(tool)
          .build();

      ask(
          &client,
          &mut params,
          "Will product MUG-7 sell out before a reorder lands?",
      )
      .await?;
      ask(
          &client,
          &mut params,
          "How about MUG-9? Can both share one order?",
      )
      .await?;
      Ok(())
  }
  ```
</CodeGroup>

```text Output wrap
> Will product MUG-7 sell out before a reorder lands?
...
Turn: 595 output tokens, 99 for thinking
> How about MUG-9? Can both share one order?
...
Turn: 733 output tokens, 148 for thinking
```

These counts come from one run on Claude Opus 5.5. Thinking is part of the output total, and it returns as input on later requests. To change how much Claude thinks, adjust [effort](https://platform.claude.com/docs/en/build-with-claude/effort) and compare the counts.

## What you built

The loop has the three habits that every agent with thinking needs: read blocks by type, send each response back whole, and only add to the history. Before production, handle the other [stop reasons](https://platform.claude.com/docs/en/build-with-claude/handling-stop-reasons), such as `max_tokens`, and limit the number of requests in a turn. The [tool runner](https://platform.claude.com/docs/en/agents-and-tools/tool-use/tool-runner) runs the same loop for you.