---
title: Comparing effort levels
url: https://platform.claude.com/docs/en/build-with-claude/thinking/examples/comparing-effort-levels
description: Send one prompt at every effort level and compare tokens and time.
featureMetadata:
  status: stable
  zdr:
    eligibility: eligible
    note: Restrictions apply to [Covered Models](https://platform.claude.com/docs/en/manage-claude/api-and-data-retention#model-specific-data-retention-requirements).
  supportedModels:
    - claude-fable-5-2
    - claude-mythos-5-2
    - claude-fable-5-1
    - claude-mythos-5-1
    - claude-fable-5
    - claude-mythos-5
    - claude-mythos-preview
    - claude-opus-5-6
    - claude-opus-5-5
    - claude-opus-5
    - claude-sonnet-5-6
    - claude-sonnet-5-5
    - claude-sonnet-5
    - claude-haiku-5-5
    - claude-opus-4-8
    - claude-opus-4-7
    - claude-opus-4-6
    - claude-sonnet-4-6
    - claude-opus-4-5-20251101
  supportedPlatforms:
    Claude API: stable
    Amazon Bedrock: stable
    Amazon Bedrock (bedrock-runtime): stable
    Claude Platform on AWS: stable
    Claude Models on Google Cloud (Anthropic managed): stable
    Claude Models on Google Cloud (Google managed): stable
    Microsoft Foundry: stable
---

[Effort](https://platform.claude.com/docs/en/build-with-claude/effort) sets how many tokens Claude spends on a response, and each model is calibrated differently. Run a sweep when you adopt a model or tune a route. Replace the prompt with real requests from your app and read the answers too.

## Loop over the levels

The program changes only `effort` and prints output tokens, thinking tokens, and time for each level.

<CodeGroup exclude="shell">
  ```python Python
  client = anthropic.Anthropic()

  prompt = (
      "A team of 6 engineers runs a monolith with 40 deploys a "
      "week. Should they split it into microservices? Give a "
      "recommendation in under 200 words."
  )

  for effort in ("low", "medium", "high", "xhigh", "max"):
      started = time.monotonic()
      response = client.messages.create(
          model="claude-opus-5-6",
          max_tokens=16000,
          output_config={"effort": effort},
          messages=[{"role": "user", "content": prompt}],
      )
      seconds = time.monotonic() - started
      details = response.usage.output_tokens_details
      thinking = details.thinking_tokens if details else 0
      output = response.usage.output_tokens
      print(f"{effort}: {output} output, {thinking} thinking, {seconds:.1f}s")
  ```

  ```typescript TypeScript
  const client = new Anthropic();

  const prompt =
    "A team of 6 engineers runs a monolith with 40 deploys a " +
    "week. Should they split it into microservices? Give a " +
    "recommendation in under 200 words.";

  for (const effort of ["low", "medium", "high", "xhigh", "max"] as const) {
    const started = Date.now();
    const response = await client.messages.create({
      model: "claude-opus-5-6",
      max_tokens: 16000,
      output_config: { effort },
      messages: [{ role: "user", content: prompt }]
    });
    const seconds = ((Date.now() - started) / 1000).toFixed(1);
    const details = response.usage.output_tokens_details;
    const thinking = details?.thinking_tokens ?? 0;
    const output = response.usage.output_tokens;
    console.log(`${effort}: ${output} output, ${thinking} thinking, ${seconds}s`);
  }
  ```

  ```csharp C#
  AnthropicClient client = new();

  var prompt =
      "A team of 6 engineers runs a monolith with 40 deploys a "
      + "week. Should they split it into microservices? Give a "
      + "recommendation in under 200 words.";

  Effort[] levels =
      [Effort.Low, Effort.Medium, Effort.High, Effort.Xhigh, Effort.Max];

  foreach (var effort in levels)
  {
      var timer = Stopwatch.StartNew();
      var response = await client.Messages.Create(new MessageCreateParams
      {
          Model = Model.ClaudeOpus5_6,
          MaxTokens = 16000,
          OutputConfig = new OutputConfig { Effort = effort },
          Messages = [new UserMessageParam { Content = prompt }],
      });
      var seconds = timer.Elapsed.TotalSeconds;
      var details = response.Usage.OutputTokensDetails;
      var thinking = details?.ThinkingTokens ?? 0;
      var output = response.Usage.OutputTokens;
      var name = effort.ToString().ToLower();
      Console.WriteLine(
          $"{name}: {output} output, {thinking} thinking, {seconds:F1}s");
  }
  ```

  ```go Go
  client := anthropic.NewClient()

  prompt := "A team of 6 engineers runs a monolith with 40 deploys a " +
  	"week. Should they split it into microservices? Give a " +
  	"recommendation in under 200 words."

  levels := []anthropic.OutputConfigEffort{
  	"low", "medium", "high", "xhigh", "max",
  }

  for _, effort := range levels {
  	started := time.Now()
  	params := anthropic.MessageNewParams{
  		Model:        anthropic.ModelClaudeOpus5_6,
  		MaxTokens:    16000,
  		OutputConfig: anthropic.OutputConfigParam{Effort: effort},
  		Messages: []anthropic.MessageParam{
  			anthropic.NewUserMessage(anthropic.NewTextBlock(prompt)),
  		},
  	}
  	response, err := client.Messages.New(context.Background(), params)
  	if err != nil {
  		log.Fatal(err)
  	}
  	fmt.Printf("%s: %d output, %d thinking, %.1fs\n",
  		effort,
  		response.Usage.OutputTokens,
  		response.Usage.OutputTokensDetails.ThinkingTokens,
  		time.Since(started).Seconds(),
  	)
  }
  ```

  ```java Java
  AnthropicClient client = AnthropicOkHttpClient.fromEnv();

  String prompt = "A team of 6 engineers runs a monolith with 40 "
      + "deploys a week. Should they split it into microservices? "
      + "Give a recommendation in under 200 words.";

  var levels = List.of("low", "medium", "high", "xhigh", "max");
  for (String effort : levels) {
      long started = System.nanoTime();
      var params = MessageCreateParams.builder()
          .model(Model.CLAUDE_OPUS_5_6)
          .maxTokens(16000L)
          .outputConfig(OutputConfig.builder()
              .effort(OutputConfig.Effort.of(effort))
              .build())
          .addUserMessage(prompt)
          .build();
      Message response = client.messages().create(params);
      double seconds = (System.nanoTime() - started) / 1e9;
      long thinking = response.usage().outputTokensDetails()
          .map(details -> details.thinkingTokens())
          .orElse(0L);
      long output = response.usage().outputTokens();
      IO.println("%s: %d output, %d thinking, %.1fs"
          .formatted(effort, output, thinking, seconds));
  }
  ```

  ```php PHP
  $client = new Client();

  $prompt = 'A team of 6 engineers runs a monolith with 40 deploys a '
      . 'week. Should they split it into microservices? Give a '
      . 'recommendation in under 200 words.';

  foreach (['low', 'medium', 'high', 'xhigh', 'max'] as $effort) {
      $started = microtime(true);
      $response = $client->messages->create(
          model: Model::CLAUDE_OPUS_5_6,
          maxTokens: 16000,
          outputConfig: ['effort' => $effort],
          messages: [['role' => 'user', 'content' => $prompt]],
      );
      $seconds = microtime(true) - $started;
      $details = $response->usage->outputTokensDetails;
      $thinking = $details === null ? 0 : $details->thinkingTokens;
      $output = $response->usage->outputTokens;
      printf(
          "%s: %d output, %d thinking, %.1fs\n",
          $effort,
          $output,
          $thinking,
          $seconds,
      );
  }
  ```

  ```ruby Ruby
  client = Anthropic::Client.new

  prompt = "A team of 6 engineers runs a monolith with 40 deploys a " \
    "week. Should they split it into microservices? Give a " \
    "recommendation in under 200 words."

  %i[low medium high xhigh max].each do |effort|
    started = Process.clock_gettime(Process::CLOCK_MONOTONIC)
    response = client.messages.create(
      model: Anthropic::Model::CLAUDE_OPUS_5_6,
      max_tokens: 16_000,
      output_config: {effort: effort},
      messages: [{role: "user", content: prompt}]
    )
    seconds = Process.clock_gettime(Process::CLOCK_MONOTONIC) - started
    thinking = response.usage.output_tokens_details&.thinking_tokens || 0
    output = response.usage.output_tokens
    puts "#{effort}: #{output} output, " \
      "#{thinking} thinking, #{seconds.round(1)}s"
  end
  ```

  ```rust Rust
  let client = Client::from_env()?;

  let prompt = "A team of 6 engineers runs a monolith with 40 \
      deploys a week. Should they split it into microservices? \
      Give a recommendation in under 200 words.";

  use EffortLevel::{High, Low, Max, Medium, XHigh};
  for effort in [Low, Medium, High, XHigh, Max] {
      let started = Instant::now();
      let params = MessageCreateParams::builder()
          .model(Model::ClaudeOpus5_6)
          .max_tokens(16_000)
          .output_config(OutputConfig::new().effort(effort.clone()))
          .messages([MessageParam::user(prompt)])
          .build();
      let response = client.messages().create(params).await?;
      let seconds = started.elapsed().as_secs_f64();
      let details = response.usage.output_tokens_details;
      let thinking = details.map_or(0, |details| details.thinking_tokens);
      let output = response.usage.output_tokens;
      println!(
          "{effort}: {output} output, \
           {thinking} thinking, {seconds:.1}s"
      );
  }
  ```
</CodeGroup>

## Result

These counts are the range from three runs on Claude Opus 5.5. Yours depend on the prompt and the model.

| Level | Output tokens | Thinking tokens |
| ----- | ----- | ----- |
| `low` | 468–495 | 14–16 |
| `medium` | 540–569 | 77–97 |
| `high` | 450–578 | 19–116 |
| `xhigh` | 655–722 | 234–275 |
| `max` | 3,352–6,835 | 2,958–6,427 |

## What you’ll notice

* **Thinking carries the difference:** The visible reply stayed at about 400–480 tokens at every level, because the prompt set its length.
* **Runs vary:** One run at `high` used less thinking than any run at `medium`. Use many prompts and compare averages.
* **The top level costs much more:** `max` used about 5–10 times the output tokens of `xhigh` here. Use it only where you measure a gain.
* **Levels differ by model:** Remove any level that your model lacks. [Models that support `max` and `xhigh`](https://platform.claude.com/docs/en/build-with-claude/effort#models-that-support-max-and-xhigh), in Effort, lists them.