---
title: Reading the requests of a Messages API tool loop
url: https://platform.claude.com/docs/en/build-with-claude/thinking/examples/reading-the-requests-of-a-tool-loop
description: Follow the two requests and responses behind one tool call, field by field.
featureMetadata:
  status: stable
  zdr:
    eligibility: eligible
    note: Restrictions apply to [Covered Models](https://platform.claude.com/docs/en/manage-claude/api-and-data-retention#model-specific-data-retention-requirements).
  supportedModels:
    - claude-fable-5-2
    - claude-mythos-5-2
    - claude-fable-5-1
    - claude-mythos-5-1
    - claude-fable-5
    - claude-mythos-5
    - claude-mythos-preview
    - claude-opus-5-6
    - claude-opus-5-5
    - claude-opus-5
    - claude-sonnet-5-6
    - claude-sonnet-5-5
    - claude-sonnet-5
    - claude-haiku-5-5
    - claude-haiku-4-5-20251001
    - claude-opus-4-8
    - claude-opus-4-7
    - claude-opus-4-6
    - claude-sonnet-4-6
    - claude-opus-4-5-20251101
  supportedPlatforms:
    Claude API: stable
    Amazon Bedrock: stable
    Amazon Bedrock (bedrock-runtime): stable
    Claude Platform on AWS: stable
    Claude Models on Google Cloud (Anthropic managed): stable
    Claude Models on Google Cloud (Google managed): stable
    Microsoft Foundry: stable
---

The [Messages API](https://platform.claude.com/docs/en/build-with-claude/working-with-messages) takes a conversation and returns Claude’s next message. When Claude calls a tool, one answer takes two requests, and your code builds the second from the first response. Read the bodies when you call the API without an SDK, or debug what your code sends.

## The first request and the tool call

The request defines the tool and asks the question.

```json Request
{
  "model": "claude-opus-5-6",
  "max_tokens": 4096,
  "tools": [
    {
      "name": "get_weather",
      "description": "Get the weather forecast for a city.",
      "input_schema": {
        "type": "object",
        "properties": { "city": { "type": "string" } },
        "required": ["city"]
      }
    }
  ],
  "messages": [{ "role": "user", "content": "What should I pack for Lands End today?" }]
}
```

Claude thinks, calls the tool, and stops.

```json Response
{
  "id": "msg_014p7gG3wDgGV9EUtLvnow3U",
  "role": "assistant",
  "content": [
    { "type": "thinking", "thinking": "", "signature": "EosnCkYICxIMMb3L" },
    {
      "type": "tool_use",
      "id": "toolu_01T1x1fJ34qAmk2tNTrN7Up6",
      "name": "get_weather",
      "input": { "city": "San Francisco" }
    }
  ],
  "model": "claude-opus-5-6",
  "stop_reason": "tool_use",
  "usage": { "input_tokens": 610, "output_tokens": 74 }
}
```

## The second request and the answer

The request repeats everything, then adds the response’s content and the tool’s result.

```json Request
{
  "model": "claude-opus-5-6",
  "max_tokens": 4096,
  "tools": [
    {
      "name": "get_weather",
      "description": "Get the weather forecast for a city.",
      "input_schema": {
        "type": "object",
        "properties": { "city": { "type": "string" } },
        "required": ["city"]
      }
    }
  ],
  "messages": [
    { "role": "user", "content": "What should I pack for Lands End today?" },
    {
      "role": "assistant",
      "content": [
        { "type": "thinking", "thinking": "", "signature": "EosnCkYICxIMMb3L" },
        {
          "type": "tool_use",
          "id": "toolu_01T1x1fJ34qAmk2tNTrN7Up6",
          "name": "get_weather",
          "input": { "city": "San Francisco" }
        }
      ]
    },
    {
      "role": "user",
      "content": [
        {
          "type": "tool_result",
          "tool_use_id": "toolu_01T1x1fJ34qAmk2tNTrN7Up6",
          "content": "Morning fog, then sun. High of 64°F, wind 15 mph."
        }
      ]
    }
  ]
}
```

```json Response
{
  "id": "msg_018gCsTGsXkYJVqYPxTgDHBU",
  "role": "assistant",
  "content": [{ "type": "text", "text": "Bring a windbreaker, sunglasses, and water." }],
  "model": "claude-opus-5-6",
  "stop_reason": "end_turn",
  "usage": { "input_tokens": 720, "output_tokens": 41 }
}
```

## What you’ll notice

* **The stop reason drives the loop:** `tool_use` calls for another request, and `end_turn` ends it. [Stop reasons](https://platform.claude.com/docs/en/build-with-claude/handling-stop-reasons) lists the rest.
* **The thinking block goes back:** Its text is empty, and it’s still required during tool use. [Thinking with tool use](https://platform.claude.com/docs/en/build-with-claude/thinking/reference/tool-use) has the rules.
* **The IDs match:** `tool_use_id` repeats the call’s `id`, and the result is in a `user` message. [Handle tool calls](https://platform.claude.com/docs/en/agents-and-tools/tool-use/handle-tool-calls) has the fields.
* **Input grows:** The second request is billed for the tool, the question, the call, and the result.