---
title: Reminding a quiet agent to send progress updates
url: https://platform.claude.com/docs/en/build-with-claude/thinking/examples/reminding-a-quiet-agent-to-send-progress-updates
description: Count silent tool-calling steps, and send a turn-scoped system message that asks Claude for an update.
featureMetadata:
  status: beta
  betaHeader: thinking-display-updates-2026-08-18
  zdr:
    eligibility: eligible
    note: Restrictions apply to [Covered Models](https://platform.claude.com/docs/en/manage-claude/api-and-data-retention#model-specific-data-retention-requirements).
  supportedModels:
    - claude-fable-5-2
    - claude-mythos-5-2
    - claude-fable-5-1
    - claude-mythos-5-1
    - claude-fable-5
    - claude-opus-5-6
    - claude-opus-5-5
    - claude-sonnet-5-6
    - claude-sonnet-5-5
  supportedPlatforms:
    Claude API: beta
    Amazon Bedrock: beta
    Amazon Bedrock (bedrock-runtime):
      availability: beta
      note: Send the beta in the `anthropic_beta` array of the request body.
    Claude Platform on AWS: beta
    Claude Models on Google Cloud (Anthropic managed): beta
    Claude Models on Google Cloud (Google managed): beta
    Microsoft Foundry: beta
---

[Turn-scoped system messages](https://platform.claude.com/docs/en/build-with-claude/mid-conversation-system-messages#turn-scoped-system-messages) give Claude an instruction that lasts until the next user message. During a long run of tool calls, an agent can go quiet while a person waits. Send a reminder only after several silent steps, so that it arrives only when it’s needed.

## Count silent steps and send the reminder

The loop asks for [progress updates](https://platform.claude.com/docs/en/build-with-claude/thinking/progress-updates) with `display`, counts steps that show the user nothing, and appends the reminder after the tool results.

<CodeGroup exclude="shell">
  ```python Python
  client = anthropic.Anthropic()

  REMINDER = (
      "The user hasn't heard from you in a while: "
      "say in a few words what you're doing, then continue."
  )
  QUIET_LIMIT = 5
  MAX_REMINDERS = 3
  FILES = {
      "app.py": "from db import connect\nconnect()\n",
      "db.py": "def connect():\n    raise TimeoutError\n",
  }

  tools: list[BetaToolParam] = [
      {
          "name": "read_file",
          "description": "Read a text file from the project.",
          "input_schema": {
              "type": "object",
              "properties": {"path": {"type": "string"}},
              "required": ["path"],
          },
      }
  ]
  messages: list[BetaMessageParam] = [
      {"role": "user", "content": "Find out why app.py fails at startup."}
  ]
  quiet_steps = 0
  reminders = 0

  while True:
      response = client.beta.messages.create(
          model="claude-opus-5-6",
          max_tokens=16000,
          betas=[
              "thinking-display-updates-2026-08-18",
              "mid-conversation-system-clear-at-2026-08-21",
          ],
          tools=tools,
          messages=messages,
          # Progress updates come back with text
          thinking={"type": "adaptive", "display": "updates"},
      )
      messages.append({"role": "assistant", "content": response.content})

      spoke = False
      results: list[BetaToolResultBlockParam] = []
      for block in response.content:
          match block.type:
              case "text" if block.text:
                  print(block.text)
                  spoke = True
              case "thinking" if block.thinking:
                  print(f"[update] {block.thinking}")
                  spoke = True
              case "tool_use":
                  path = str(block.input.get("path"))
                  results.append(
                      {
                          "type": "tool_result",
                          "tool_use_id": block.id,
                          "content": FILES.get(path, f"File not found: {path}"),
                          "is_error": path not in FILES,
                      }
                  )
      if response.stop_reason != "tool_use":
          break
      messages.append({"role": "user", "content": results})

      if spoke:
          quiet_steps = reminders = 0
      else:
          quiet_steps += 1
      if quiet_steps >= QUIET_LIMIT and reminders < MAX_REMINDERS:
          messages.append(
              {
                  "role": "system",
                  "content": REMINDER,
                  "clear_at": "next_user_message",
              }
          )
          quiet_steps = 0
          reminders += 1
  ```

  ```typescript TypeScript
  const client = new Anthropic();

  const REMINDER =
    "The user hasn't heard from you in a while: " +
    "say in a few words what you're doing, then continue.";
  const QUIET_LIMIT = 5;
  const MAX_REMINDERS = 3;
  const FILES = new Map([
    ["app.py", "from db import connect\nconnect()\n"],
    ["db.py", "def connect():\n    raise TimeoutError\n"]
  ]);

  const tools: Anthropic.Beta.Messages.BetaTool[] = [
    {
      name: "read_file",
      description: "Read a text file from the project.",
      input_schema: {
        type: "object",
        properties: { path: { type: "string" } },
        required: ["path"]
      }
    }
  ];
  const messages: Anthropic.Beta.Messages.BetaMessageParam[] = [
    { role: "user", content: "Find out why app.py fails at startup." }
  ];
  let quietSteps = 0;
  let reminders = 0;

  while (true) {
    const response = await client.beta.messages.create({
      model: "claude-opus-5-6",
      max_tokens: 16000,
      betas: [
        "thinking-display-updates-2026-08-18",
        "mid-conversation-system-clear-at-2026-08-21"
      ],
      tools,
      messages,
      // Progress updates come back with text
      thinking: { type: "adaptive", display: "updates" }
    });
    messages.push({ role: "assistant", content: response.content });

    let spoke = false;
    const results: Anthropic.Beta.Messages.BetaToolResultBlockParam[] = [];
    for (const block of response.content) {
      switch (block.type) {
        case "text":
          if (block.text) {
            console.log(block.text);
            spoke = true;
          }
          break;
        case "thinking":
          if (block.thinking) {
            console.log(`[update] ${block.thinking}`);
            spoke = true;
          }
          break;
        case "tool_use": {
          const { path } = block.input as { path: string };
          const text = FILES.get(path);
          results.push({
            type: "tool_result",
            tool_use_id: block.id,
            content: text ?? `File not found: ${path}`,
            is_error: text === undefined
          });
          break;
        }
      }
    }
    if (response.stop_reason !== "tool_use") {
      break;
    }
    messages.push({ role: "user", content: results });

    if (spoke) {
      quietSteps = 0;
      reminders = 0;
    } else {
      quietSteps += 1;
    }

    if (quietSteps >= QUIET_LIMIT && reminders < MAX_REMINDERS) {
      messages.push({
        role: "system",
        content: REMINDER,
        clear_at: "next_user_message"
      });
      quietSteps = 0;
      reminders += 1;
    }
  }
  ```

  ```csharp C#
  AnthropicClient client = new();

  const string Reminder =
      "The user hasn't heard from you in a while: "
      + "say in a few words what you're doing, then continue.";
  const int QuietLimit = 5;
  const int MaxReminders = 3;
  Dictionary<string, string> files = new()
  {
      ["app.py"] = "from db import connect\nconnect()\n",
      ["db.py"] = "def connect():\n    raise TimeoutError\n",
  };

  List<BetaToolUnion> tools =
  [
      new BetaTool
      {
          Name = "read_file",
          Description = "Read a text file from the project.",
          InputSchema = new InputSchema
          {
              Properties = new Dictionary<string, JsonElement>
              {
                  ["path"] = JsonSerializer.SerializeToElement(
                      new { type = "string" }
                  ),
              },
              Required = ["path"],
          },
      },
  ];
  List<BetaMessageParam> messages =
  [
      new BetaUserMessageParam
      {
          Content = "Find out why app.py fails at startup.",
      },
  ];
  var quietSteps = 0;
  var reminders = 0;

  while (true)
  {
      var response = await client.Beta.Messages.Create(new()
      {
          Model = Model.ClaudeOpus5_6,
          MaxTokens = 16000,
          Betas =
          [
              "thinking-display-updates-2026-08-18",
              "mid-conversation-system-clear-at-2026-08-21",
          ],
          Tools = tools,
          Messages = messages,
          // Progress updates come back with text
          Thinking = new BetaThinkingConfigAdaptive
          {
              Display = Display.Updates,
          },
      });
      messages.Add(new BetaAssistantMessageParam
      {
          Content = response.Content
              .Select(block => new BetaContentBlockParam(block.Json))
              .ToList(),
      });

      var spoke = false;
      List<BetaContentBlockParam> results = [];
      foreach (var block in response.Content)
      {
          if (block.TryPickText(out var text) && text.Text != "")
          {
              Console.WriteLine(text.Text);
              spoke = true;
          }
          else if (block.TryPickThinking(out var thinking)
              && thinking.Thinking != "")
          {
              Console.WriteLine($"[update] {thinking.Thinking}");
              spoke = true;
          }
          else if (block.TryPickToolUse(out var toolUse))
          {
              var path = toolUse.Input["path"].GetString() ?? "";
              var found = files.TryGetValue(path, out var content);
              results.Add(new BetaToolResultBlockParam
              {
                  ToolUseID = toolUse.ID,
                  Content = content ?? $"File not found: {path}",
                  IsError = !found,
              });
          }
      }
      if (response.StopReason != BetaStopReason.ToolUse)
      {
          break;
      }
      messages.Add(new BetaUserMessageParam { Content = results });

      if (spoke)
      {
          quietSteps = reminders = 0;
      }
      else
      {
          quietSteps++;
      }
      if (quietSteps >= QuietLimit && reminders < MaxReminders)
      {
          messages.Add(new BetaSystemMessageParam
          {
              Content = Reminder,
              ClearAt = ClearAt.NextUserMessage,
          });
          quietSteps = 0;
          reminders++;
      }
  }
  ```

  ```go Go
  const (
  	reminder = "The user hasn't heard from you in a while: " +
  		"say in a few words what you're doing, then continue."
  	quietLimit   = 5
  	maxReminders = 3
  )

  var files = map[string]string{
  	"app.py": "from db import connect\nconnect()\n",
  	"db.py":  "def connect():\n    raise TimeoutError\n",
  }

  func main() {
  	client := anthropic.NewClient()

  	tools := []anthropic.BetaToolUnionParam{
  		{OfTool: &anthropic.BetaToolParam{
  			Name: "read_file",
  			Description: anthropic.String(
  				"Read a text file from the project.",
  			),
  			InputSchema: anthropic.BetaToolInputSchemaParam{
  				Properties: map[string]any{
  					"path": map[string]any{"type": "string"},
  				},
  				Required: []string{"path"},
  			},
  		}},
  	}
  	messages := []anthropic.BetaMessageParam{
  		anthropic.NewBetaUserMessage(
  			anthropic.NewBetaTextBlock(
  				"Find out why app.py fails at startup.",
  			),
  		),
  	}
  	quietSteps, reminders := 0, 0
  	// Progress updates come back with text
  	thinking := anthropic.BetaThinkingConfigParamUnion{
  		OfAdaptive: &anthropic.BetaThinkingConfigAdaptiveParam{
  			Display: anthropic.BetaThinkingConfigAdaptiveDisplayUpdates,
  		},
  	}
  	reminderMessage := anthropic.BetaSystemMessageParam{
  		Content: []anthropic.BetaSystemMessageParamContentUnion{
  			{OfText: &anthropic.BetaTextBlockParam{Text: reminder}},
  		},
  		ClearAt: anthropic.BetaSystemMessageParamClearAtNextUserMessage,
  	}

  	ctx := context.Background()
  	for {
  		params := anthropic.BetaMessageNewParams{
  			Model:     anthropic.ModelClaudeOpus5_6,
  			MaxTokens: 16000,
  			Betas: []anthropic.AnthropicBeta{
  				"thinking-display-updates-2026-08-18",
  				"mid-conversation-system-clear-at-2026-08-21",
  			},
  			Tools:    tools,
  			Messages: messages,
  			Thinking: thinking,
  		}
  		response, err := client.Beta.Messages.New(ctx, params)
  		if err != nil {
  			log.Fatal(err)
  		}
  		messages = append(messages, response.ToParam())

  		spoke := false
  		var results []anthropic.BetaContentBlockParamUnion
  		for _, block := range response.Content {
  			switch b := block.AsAny().(type) {
  			case anthropic.BetaTextBlock:
  				if b.Text != "" {
  					fmt.Println(b.Text)
  					spoke = true
  				}
  			case anthropic.BetaThinkingBlock:
  				if b.Thinking != "" {
  					fmt.Println("[update]", b.Thinking)
  					spoke = true
  				}
  			case anthropic.BetaToolUseBlock:
  				var input struct {
  					Path string `json:"path"`
  				}
  				raw := []byte(b.JSON.Input.Raw())
  				if err := json.Unmarshal(raw, &input); err != nil {
  					log.Fatal(err)
  				}
  				text, found := files[input.Path]
  				if !found {
  					text = "File not found: " + input.Path
  				}
  				results = append(
  					results,
  					anthropic.NewBetaToolResultBlock(b.ID, text, !found),
  				)
  			}
  		}
  		if response.StopReason != anthropic.BetaStopReasonToolUse {
  			break
  		}
  		messages = append(
  			messages,
  			anthropic.NewBetaUserMessage(results...),
  		)

  		if spoke {
  			quietSteps, reminders = 0, 0
  		} else {
  			quietSteps++
  		}
  		if quietSteps >= quietLimit && reminders < maxReminders {
  			messages = append(messages, anthropic.BetaMessageParam{
  				OfSystem: &reminderMessage,
  			})
  			quietSteps = 0
  			reminders++
  		}
  	}
  }
  ```

  ```java Java
  static final String REMINDER =
      "The user hasn't heard from you in a while: "
          + "say in a few words what you're doing, then continue.";
  static final int QUIET_LIMIT = 5;
  static final int MAX_REMINDERS = 3;
  static final Map<String, String> FILES = Map.of(
      "app.py", "from db import connect\nconnect()\n",
      "db.py", "def connect():\n    raise TimeoutError\n");

  record ReadFile(String path) {}

  void main() {
      AnthropicClient client = AnthropicOkHttpClient.fromEnv();

      BetaTool readFile = BetaTool.builder()
          .name("read_file")
          .description("Read a text file from the project.")
          .inputSchema(BetaTool.InputSchema.builder()
              .properties(
                  JsonValue.from(Map.of("path", Map.of("type", "string"))))
              .required(List.of("path"))
              .build())
          .build();
      List<BetaMessageParam> messages = new ArrayList<>();
      messages.add(
          BetaMessageParam.ofUser("Find out why app.py fails at startup."));
      int quietSteps = 0;
      int reminders = 0;

      while (true) {
          var params = MessageCreateParams.builder()
              .model(Model.CLAUDE_OPUS_5_6)
              .maxTokens(16000)
              .addBeta("thinking-display-updates-2026-08-18")
              .addBeta("mid-conversation-system-clear-at-2026-08-21")
              .addTool(readFile)
              .messages(messages)
              // Progress updates come back with text
              .thinking(BetaThinkingConfigAdaptive.builder()
                  .display(BetaThinkingConfigAdaptive.Display.UPDATES)
                  .build())
              .build();
          BetaMessage response = client.beta().messages().create(params);
          messages.add(response.toParam());

          boolean spoke = false;
          List<BetaContentBlockParam> results = new ArrayList<>();
          for (BetaContentBlock block : response.content()) {
              switch (block.type().value()) {
                  case TEXT -> {
                      String text = block.asText().text();
                      if (!text.isEmpty()) {
                          IO.println(text);
                          spoke = true;
                      }
                  }
                  case THINKING -> {
                      String update = block.asThinking().thinking();
                      if (!update.isEmpty()) {
                          IO.println("[update] " + update);
                          spoke = true;
                      }
                  }
                  case TOOL_USE -> {
                      BetaToolUseBlock toolUse = block.asToolUse();
                      String path =
                          toolUse._input().convert(ReadFile.class).path();
                      String text =
                          FILES.getOrDefault(path, "File not found: " + path);
                      results.add(BetaContentBlockParam.ofToolResult(
                          BetaToolResultBlockParam.builder()
                              .toolUseId(toolUse.id())
                              .content(text)
                              .isError(!FILES.containsKey(path))
                              .build()));
                  }
              }
          }
          if (!response.stopReason()
                  .map(BetaStopReason.TOOL_USE::equals)
                  .orElse(false)) {
              break;
          }
          messages.add(
              BetaMessageParam.ofUserOfContentBlockParams(results));

          if (spoke) {
              quietSteps = 0;
              reminders = 0;
          } else {
              quietSteps++;
          }
          if (quietSteps >= QUIET_LIMIT && reminders < MAX_REMINDERS) {
              var reminder = BetaSystemMessageParam.builder()
                  .content(REMINDER)
                  .clearAt(BetaSystemMessageParam.ClearAt.NEXT_USER_MESSAGE)
                  .build();
              messages.add(BetaMessageParam.ofSystem(reminder));
              quietSteps = 0;
              reminders++;
          }
      }
  }
  ```

  ```php PHP
  $client = new Client();

  const REMINDER = "The user hasn't heard from you in a while: "
      . "say in a few words what you're doing, then continue.";
  const QUIET_LIMIT = 5;
  const MAX_REMINDERS = 3;
  const FILES = [
      'app.py' => "from db import connect\nconnect()\n",
      'db.py' => "def connect():\n    raise TimeoutError\n",
  ];

  $tools = [
      [
          'name' => 'read_file',
          'description' => 'Read a text file from the project.',
          'inputSchema' => [
              'type' => 'object',
              'properties' => ['path' => ['type' => 'string']],
              'required' => ['path'],
          ],
      ],
  ];
  $messages = [
      BetaUserMessageParam::with(content: 'Find out why app.py fails at startup.'),
  ];
  $quietSteps = 0;
  $reminders = 0;

  while (true) {
      $response = $client->beta->messages->create(
          model: Model::CLAUDE_OPUS_5_6,
          maxTokens: 16000,
          betas: [
              'thinking-display-updates-2026-08-18',
              'mid-conversation-system-clear-at-2026-08-21',
          ],
          tools: $tools,
          messages: $messages,
          // Progress updates come back with text
          thinking: ['type' => 'adaptive', 'display' => 'updates'],
      );
      $messages[] = BetaAssistantMessageParam::fromArray([
          'content' => $response->content,
      ]);

      $spoke = false;
      $results = [];
      foreach ($response->content as $block) {
          switch (true) {
              case $block instanceof \Anthropic\Beta\Messages\BetaTextBlock:
                  if ($block->text !== '') {
                      echo $block->text, PHP_EOL;
                      $spoke = true;
                  }
                  break;
              case $block instanceof \Anthropic\Beta\Messages\BetaThinkingBlock:
                  if ($block->thinking !== '') {
                      echo "[update] {$block->thinking}", PHP_EOL;
                      $spoke = true;
                  }
                  break;
              case $block instanceof \Anthropic\Beta\Messages\BetaToolUseBlock:
                  /** @var array{path: string} $input */
                  $input = $block->input;
                  $path = $input['path'];
                  $results[] = BetaToolResultBlockParam::with(
                      toolUseID: $block->id,
                      content: FILES[$path] ?? "File not found: {$path}",
                      isError: !isset(FILES[$path]),
                  );
                  break;
          }
      }
      if ($response->stopReason !== BetaStopReason::TOOL_USE->value) {
          break;
      }
      $messages[] = BetaUserMessageParam::with(content: $results);

      if ($spoke) {
          $quietSteps = $reminders = 0;
      } else {
          $quietSteps++;
      }
      if ($quietSteps >= QUIET_LIMIT && $reminders < MAX_REMINDERS) {
          $messages[] = BetaSystemMessageParam::with(
              content: REMINDER,
              clearAt: 'next_user_message',
          );
          $quietSteps = 0;
          $reminders++;
      }
  }
  ```

  ```ruby Ruby
  client = Anthropic::Client.new

  REMINDER =
    "The user hasn't heard from you in a while: " \
    "say in a few words what you're doing, then continue."
  QUIET_LIMIT = 5
  MAX_REMINDERS = 3
  FILES = {
    "app.py" => "from db import connect\nconnect()\n",
    "db.py" => "def connect():\n    raise TimeoutError\n"
  }

  tools = [
    {
      name: "read_file",
      description: "Read a text file from the project.",
      input_schema: {
        type: "object",
        properties: {path: {type: "string"}},
        required: ["path"]
      }
    }
  ]
  messages = [
    {role: "user", content: "Find out why app.py fails at startup."}
  ]
  quiet_steps = 0
  reminders = 0

  loop do
    response = client.beta.messages.create(
      model: Anthropic::Model::CLAUDE_OPUS_5_6,
      max_tokens: 16000,
      betas: [
        "thinking-display-updates-2026-08-18",
        "mid-conversation-system-clear-at-2026-08-21"
      ],
      tools: tools,
      messages: messages,
      # Progress updates come back with text
      thinking: {type: "adaptive", display: "updates"}
    )
    messages << {role: "assistant", content: response.content}

    spoke = false
    results = []
    response.content.each do |block|
      case block
      when Anthropic::Models::Beta::BetaTextBlock
        next if block.text.empty?
        puts block.text
        spoke = true
      when Anthropic::Models::Beta::BetaThinkingBlock
        next if block.thinking.empty?
        puts "[update] #{block.thinking}"
        spoke = true
      when Anthropic::Models::Beta::BetaToolUseBlock
        path = block.input[:path]
        results << {
          type: "tool_result",
          tool_use_id: block.id,
          content: FILES.fetch(path, "File not found: #{path}"),
          is_error: !FILES.key?(path)
        }
      end
    end
    break unless response.stop_reason == :tool_use

    messages << {role: "user", content: results}

    if spoke
      quiet_steps = reminders = 0
    else
      quiet_steps += 1
    end
    if quiet_steps >= QUIET_LIMIT && reminders < MAX_REMINDERS
      messages << {
        role: "system",
        content: REMINDER,
        clear_at: "next_user_message"
      }
      quiet_steps = 0
      reminders += 1
    end
  end
  ```

  ```rust Rust
  // cargo add anthropic schemars serde \
  //   --features anthropic/schemars,serde/derive
  // ...
  const REMINDER: &str = "The user hasn't heard from you in a while: \
      say in a few words what you're doing, then continue.";
  const QUIET_LIMIT: u32 = 5;
  const MAX_REMINDERS: u32 = 3;

  #[derive(Deserialize, JsonSchema)]
  struct ReadFile {
      path: String,
  }

  fn read_file(call: &BetaToolUseBlock) -> BetaToolResultBlockParam {
      match call.parse_input::<ReadFile>() {
          Ok(input) => match input.path.as_str() {
              "app.py" => call.result("from db import connect\nconnect()\n"),
              "db.py" => call.result("def connect():\n    raise TimeoutError\n"),
              path => call.error_result(format!("File not found: {path}")),
          },
          Err(error) => call.error_result(error.to_string()),
      }
  }

  #[tokio::main]
  async fn main() -> anthropic::Result<()> {
      let client = Client::from_env()?;

      let tool = BetaTool::for_type::<ReadFile>("read_file")
          .description("Read a text file from the project.");
      let question = BetaMessageParam::user("Find out why app.py fails at startup.");
      let mut params = MessageCreateParams::builder()
          .model(Model::ClaudeOpus5_6)
          .max_tokens(16_000)
          .messages([question])
          .add_beta(AnthropicBeta::ThinkingDisplayUpdates2026_08_18)
          .add_beta(AnthropicBeta::MidConversationSystemClearAt2026_08_21)
          .add_tool(tool)
          // Progress updates come back with text
          .thinking(BetaThinkingConfigAdaptive::new().display(BetaThinkingDisplayMode::Updates))
          .build();
      let (mut quiet_steps, mut reminders) = (0, 0);

      loop {
          let response = client.beta().messages().create(&params).await?;

          let mut spoke = false;
          for block in &response.content {
              match block {
                  BetaContentBlock::Text(block) if !block.text.is_empty() => {
                      println!("{}", block.text);
                      spoke = true;
                  }
                  BetaContentBlock::Thinking(block) if !block.thinking.is_empty() => {
                      println!("[update] {}", block.thinking);
                      spoke = true;
                  }
                  _ => {}
              }
          }
          if response.stop_reason != Some(BetaStopReason::ToolUse) {
              break;
          }
          let tool_results: Vec<_> = response.tool_uses().map(read_file).collect();
          params = params
              .add_message(response)
              .add_message(BetaMessageParam::user(tool_results));

          if spoke {
              (quiet_steps, reminders) = (0, 0);
          } else {
              quiet_steps += 1;
          }
          if quiet_steps >= QUIET_LIMIT && reminders < MAX_REMINDERS {
              params = params.add_message(
                  BetaSystemMessageParam::new(REMINDER)
                      .clear_at(BetaSystemMessageParamClearAt::NextUserMessage),
              );
              quiet_steps = 0;
              reminders += 1;
          }
      }
      Ok(())
  }
  ```
</CodeGroup>

## What you’ll notice

* **Display setting:** Under `"updates"`, any `thinking` block with text is a progress update. Under `"omitted"`, every block is empty, so the count would be wrong.
* **A cap on reminders:** If the turn stays quiet, stop after two or three. Claude Sonnet 5.5 can read frequent text after tool results as a prompt injection.
* **Nothing is removed:** Each reminder stays in `messages`, so the prompt cache keeps matching and later thinking blocks stay valid. [Rules and errors for turn-scoped messages](https://platform.claude.com/docs/en/build-with-claude/mid-conversation-system-messages#rules-and-errors-for-turn-scoped-messages) has the rules.
* **Without turn-scoped messages:** Where they aren’t available, ask for regular updates in the system prompt. [Keep users informed during long turns](https://platform.claude.com/docs/en/build-with-claude/prompt-engineering/prompting-claude-fable-5-2#keep-users-informed-during-long-turns) has the line for Claude Fable 5.2.
* **Measured effect:** In Anthropic’s testing on Claude Opus 5.5, the reminder roughly halved the share of coding tasks with a long silent stretch. Cost didn’t change measurably.