---
title: Streaming thinking summaries
url: https://platform.claude.com/docs/en/build-with-claude/thinking/examples/streaming-thinking-summaries
description: Show a summary of Claude's thinking as it arrives, and then the answer.
featureMetadata:
  status: stable
  zdr:
    eligibility: eligible
    note: Restrictions apply to [Covered Models](https://platform.claude.com/docs/en/manage-claude/api-and-data-retention#model-specific-data-retention-requirements).
  supportedModels:
    - claude-fable-5-2
    - claude-mythos-5-2
    - claude-fable-5-1
    - claude-mythos-5-1
    - claude-fable-5
    - claude-mythos-5
    - claude-mythos-preview
    - claude-opus-5-6
    - claude-opus-5-5
    - claude-opus-5
    - claude-sonnet-5-6
    - claude-sonnet-5-5
    - claude-sonnet-5
    - claude-haiku-5-5
    - claude-haiku-4-5-20251001
    - claude-opus-4-8
    - claude-opus-4-7
    - claude-opus-4-6
    - claude-sonnet-4-6
    - claude-opus-4-5-20251101
  supportedPlatforms:
    Claude API: stable
    Amazon Bedrock: stable
    Amazon Bedrock (bedrock-runtime): stable
    Claude Platform on AWS: stable
    Claude Models on Google Cloud (Anthropic managed): stable
    Claude Models on Google Cloud (Google managed): stable
    Microsoft Foundry: stable
---

Stream a summary of Claude’s [thinking](https://platform.claude.com/docs/en/build-with-claude/thinking) to show people how it reached the answer.

## Print thinking and text as they arrive

The request sets `display` to `"summarized"`, and the loop prints `thinking_delta` events apart from `text_delta` events.

<CodeGroup>
  ```bash cURL wrap
  # The token comes from ant auth login. A workload or key holder sends its own credential.
  curl -N https://api.anthropic.com/v1/messages \
    -H "Authorization: Bearer $(ant auth print-credentials --access-token)" \
    -H "anthropic-version: 2026-10-21" \
    -H "content-type: application/json" \
    -d '{
      "model": "claude-opus-5-6",
      "max_tokens": 16000,
      "stream": true,
      "thinking": {"type": "adaptive", "display": "summarized"},
      "messages": [{
        "role": "user",
        "content": "A $120 jacket is 25% off, and I have a $15 coupon. Sales tax is 8%. Which should the store apply first for the lowest total, and what do I pay?"
      }]
    }'
  ```

  ```bash CLI
  ant messages create --stream <<'YAML'
  model: claude-opus-5-6
  max_tokens: 16000
  thinking:
    type: adaptive
    display: summarized
  messages:
    - role: user
      content: >-
        A $120 jacket is 25% off, and I have a $15 coupon.
        Sales tax is 8%. Which should the store apply first for
        the lowest total, and what do I pay?
  YAML
  ```

  ```python Python
  client = anthropic.Anthropic()

  prompt = (
      "A $120 jacket is 25% off, and I have a $15 coupon. "
      "Sales tax is 8%. Which should the store apply first for "
      "the lowest total, and what do I pay?"
  )

  with client.messages.stream(
      model="claude-opus-5-6",
      max_tokens=16000,
      thinking={"type": "adaptive", "display": "summarized"},
      messages=[{"role": "user", "content": prompt}],
  ) as stream:
      for event in stream:
          match event.type:
              case "content_block_start":
                  print(f"\n[{event.content_block.type}]")
              case "content_block_delta":
                  delta = event.delta
                  match delta.type:
                      case "thinking_delta":
                          print(delta.thinking, end="", flush=True)
                      case "text_delta":
                          print(delta.text, end="", flush=True)
  ```

  ```typescript TypeScript
  const client = new Anthropic();

  const prompt =
    "A $120 jacket is 25% off, and I have a $15 coupon. " +
    "Sales tax is 8%. Which should the store apply first for " +
    "the lowest total, and what do I pay?";

  const stream = client.messages.stream({
    model: "claude-opus-5-6",
    max_tokens: 16000,
    thinking: { type: "adaptive", display: "summarized" },
    messages: [{ role: "user", content: prompt }]
  });

  for await (const event of stream) {
    switch (event.type) {
      case "content_block_start":
        console.log(`\n[${event.content_block.type}]`);
        break;
      case "content_block_delta":
        switch (event.delta.type) {
          case "thinking_delta":
            process.stdout.write(event.delta.thinking);
            break;
          case "text_delta":
            process.stdout.write(event.delta.text);
            break;
        }
        break;
    }
  }
  ```

  ```csharp C#
  AnthropicClient client = new();

  var prompt =
      "A $120 jacket is 25% off, and I have a $15 coupon. "
      + "Sales tax is 8%. Which should the store apply first for "
      + "the lowest total, and what do I pay?";

  var parameters = new MessageCreateParams
  {
      Model = Model.ClaudeOpus5_6,
      MaxTokens = 16000,
      Thinking = new ThinkingConfigAdaptive
      {
          Display = Display.Summarized,
      },
      Messages = [new UserMessageParam { Content = prompt }],
  };

  var stream = client.Messages.CreateStreaming(parameters);
  await foreach (var streamEvent in stream)
  {
      if (streamEvent.TryPickContentBlockStart(out var start))
      {
          Console.WriteLine($"\n[{start.ContentBlock.Type.Raw()}]");
      }
      else if (streamEvent.TryPickContentBlockDelta(out var delta))
      {
          if (delta.Delta.TryPickThinking(out var thinking))
          {
              Console.Write(thinking.Thinking);
          }
          else if (delta.Delta.TryPickText(out var text))
          {
              Console.Write(text.Text);
          }
      }
  }
  ```

  ```go Go
  client := anthropic.NewClient()

  prompt := "A $120 jacket is 25% off, and I have a $15 coupon. " +
  	"Sales tax is 8%. Which should the store apply first for " +
  	"the lowest total, and what do I pay?"

  thinking := anthropic.ThinkingConfigAdaptiveParam{
  	Display: anthropic.ThinkingConfigAdaptiveDisplaySummarized,
  }
  params := anthropic.MessageNewParams{
  	Model:     anthropic.ModelClaudeOpus5_6,
  	MaxTokens: 16000,
  	Thinking: anthropic.ThinkingConfigParamUnion{
  		OfAdaptive: &thinking,
  	},
  	Messages: []anthropic.MessageParam{
  		anthropic.NewUserMessage(anthropic.NewTextBlock(prompt)),
  	},
  }
  stream := client.Messages.NewStreaming(context.Background(), params)

  for stream.Next() {
  	switch event := stream.Current().AsAny().(type) {
  	case anthropic.ContentBlockStartEvent:
  		fmt.Printf("\n[%s]\n", event.ContentBlock.Type)
  	case anthropic.ContentBlockDeltaEvent:
  		switch delta := event.Delta.AsAny().(type) {
  		case anthropic.ThinkingDelta:
  			fmt.Print(delta.Thinking)
  		case anthropic.TextDelta:
  			fmt.Print(delta.Text)
  		}
  	}
  }
  if err := stream.Err(); err != nil {
  	log.Fatal(err)
  }
  ```

  ```java Java
  AnthropicClient client = AnthropicOkHttpClient.fromEnv();

  String prompt = "A $120 jacket is 25% off, and I have a $15 coupon. "
      + "Sales tax is 8%. Which should the store apply first for "
      + "the lowest total, and what do I pay?";

  MessageCreateParams params = MessageCreateParams.builder()
      .model(Model.CLAUDE_OPUS_5_6)
      .maxTokens(16000L)
      .thinking(ThinkingConfigAdaptive.builder()
          .display(ThinkingConfigAdaptive.Display.SUMMARIZED)
          .build())
      .addUserMessage(prompt)
      .build();

  try (var stream = client.messages().createStreaming(params)) {
      stream.stream().forEach(event -> {
          event.contentBlockStart().ifPresent(start ->
              IO.println("\n[" + start.contentBlock().type() + "]"));
          event.contentBlockDelta().ifPresent(delta -> {
              delta.delta().thinking().ifPresent(
                  thinking -> IO.print(thinking.thinking()));
              delta.delta().text().ifPresent(text -> IO.print(text.text()));
          });
      });
  }
  ```

  ```php PHP
  $client = new Client();

  $prompt = 'A $120 jacket is 25% off, and I have a $15 coupon. '
      . 'Sales tax is 8%. Which should the store apply first for '
      . 'the lowest total, and what do I pay?';

  $stream = $client->messages->createStream(
      model: Model::CLAUDE_OPUS_5_6,
      maxTokens: 16000,
      thinking: ['type' => 'adaptive', 'display' => 'summarized'],
      messages: [['role' => 'user', 'content' => $prompt]],
  );

  foreach ($stream as $event) {
      switch (true) {
          case $event instanceof \Anthropic\Messages\RawContentBlockStartEvent:
              echo "\n[{$event->contentBlock->type}]\n";
              break;
          case $event instanceof \Anthropic\Messages\RawContentBlockDeltaEvent:
              switch (true) {
                  case $event->delta instanceof \Anthropic\Messages\ThinkingDelta:
                      echo $event->delta->thinking;
                      break;
                  case $event->delta instanceof \Anthropic\Messages\TextDelta:
                      echo $event->delta->text;
                      break;
              }
              break;
      }
  }
  ```

  ```ruby Ruby
  client = Anthropic::Client.new

  prompt = "A $120 jacket is 25% off, and I have a $15 coupon. " \
    "Sales tax is 8%. Which should the store apply first for " \
    "the lowest total, and what do I pay?"

  stream = client.messages.stream(
    model: Anthropic::Model::CLAUDE_OPUS_5_6,
    max_tokens: 16_000,
    thinking: {type: :adaptive, display: :summarized},
    messages: [{role: "user", content: prompt}]
  )

  stream.each do |event|
    case event
    when Anthropic::Models::RawContentBlockStartEvent
      puts "\n[#{event.content_block.type}]"
    when Anthropic::Streaming::ThinkingEvent
      print event.thinking
    when Anthropic::Streaming::TextEvent
      print event.text
    end
  end
  ```

  ```rust Rust
  let client = Client::from_env()?;

  let prompt = "A $120 jacket is 25% off, and I have a $15 coupon. \
      Sales tax is 8%. Which should the store apply first for \
      the lowest total, and what do I pay?";

  let thinking = ThinkingConfigAdaptive::new().display(ThinkingDisplayMode::Summarized);
  let params = MessageCreateParams::builder()
      .model(Model::ClaudeOpus5_6)
      .max_tokens(16_000)
      .thinking(thinking)
      .messages([MessageParam::user(prompt)])
      .build();

  let mut stream = client.messages().create_stream(params).await?;
  while let Some(event) = stream.try_next().await? {
      match event {
          MessageStreamEvent::ContentBlockStart(event) => {
              println!("\n[{}]", event.content_block.kind());
          }
          MessageStreamEvent::ContentBlockDelta(event) => match event.delta {
              ContentBlockDelta::Thinking(delta) => {
                  print!("{}", delta.thinking)
              }
              ContentBlockDelta::Text(delta) => {
                  print!("{}", delta.text)
              }
              _ => {}
          },
          _ => {}
      }
      stdout().flush()?;
  }
  ```
</CodeGroup>

## Result

The SDK programs print a label when each block starts. The summary here is an illustration.

```text Output wrap
[thinking]
Compare both orders. Discount first gives $75.00, and coupon first gives $78.75. Add 8% tax to the lower one.
[text]
**Apply the 25% discount first, then the $15 coupon.** You'll pay **$81.00**. ...
```

## What you’ll notice

* **The block is optional:** Claude can skip thinking, and the stream then starts with text.
* **Text comes in bursts:** Thinking can arrive in large chunks, with pauses between them.
* **Some summaries arrive late:** On Claude Opus 5.6 and Claude Sonnet 5.6, the [summary arrives after the reasoning ends](https://platform.claude.com/docs/en/build-with-claude/thinking/reference/blocks#summaries-that-dont-stream), so the code prints it after a pause. To show status during the pause, use [thinking titles](https://platform.claude.com/docs/en/build-with-claude/thinking/titles).
* **The signature comes last:** To continue the conversation, build the final message with the SDK’s helper so that the signature is kept. [Thinking block streaming](https://platform.claude.com/docs/en/build-with-claude/thinking/reference/blocks#streaming), in Thinking blocks, has the event order.

## More on thinking

<CardGroup cols={2}>
  <Card title="Thinking" icon="brain" href="https://platform.claude.com/docs/en/build-with-claude/thinking">
    Let Claude reason through a problem before it answers, and choose how much of that reasoning you see.
  </Card>

  <Card title="Pricing" icon="coins" href="https://platform.claude.com/docs/en/build-with-claude/thinking/pricing">
    How thinking tokens are billed, where the response reports them, and how to limit what thinking costs.
  </Card>

  <Card title="Troubleshooting" icon="tool" href="https://platform.claude.com/docs/en/build-with-claude/thinking-troubleshooting">
    Fix empty or missing thinking blocks, cut-off answers, lost cache hits, and errors about thinking blocks.
  </Card>

  <Card title="FAQ" icon="help" href="https://platform.claude.com/docs/en/build-with-claude/thinking/faq">
    Short answers about what thinking shows, what it costs, and what to store and send back.
  </Card>
</CardGroup>

## Reference

<CardGroup cols={2}>
  <Card title="Thinking configuration" icon="file" href="https://platform.claude.com/docs/en/build-with-claude/thinking/reference/configuration">
    The `thinking` field, what each model does with each value, display defaults, and the limits that apply with thinking.
  </Card>

  <Card title="Thinking blocks" icon="file" href="https://platform.claude.com/docs/en/build-with-claude/thinking/reference/blocks">
    The thinking and redacted thinking blocks in a response, their summaries and signatures, how they stream, and how to send them back.
  </Card>

  <Card title="Thinking with tool use" icon="file" href="https://platform.claude.com/docs/en/build-with-claude/thinking/reference/tool-use">
    How thinking works in a tool loop, with the blocks to send back, changes during a turn, tool choice, and where thinking appears.
  </Card>

  <Card title="Thinking context and caching" icon="file" href="https://platform.claude.com/docs/en/build-with-claude/thinking/reference/context-and-caching">
    Which earlier thinking blocks each model keeps, how thinking counts against the context window, and what invalidates the prompt cache.
  </Card>
</CardGroup>

## More examples

<CardGroup cols={2}>
  <Card title="Build an agent that thinks across tool calls" icon="graduation-cap" href="https://platform.claude.com/docs/en/build-with-claude/thinking/examples/think-with-tools-across-turns">
    Build a small inventory agent that reasons between tool calls and keeps its reasoning from one turn to the next.
  </Card>
</CardGroup>