---
title: Thinking examples
url: https://platform.claude.com/docs/en/build-with-claude/thinking/examples
description: See thinking in use, with a sample and its result.
---

<CardGroup cols={2}>
  <Card title="Streaming thinking summaries" icon="lightbulb" href="https://platform.claude.com/docs/en/build-with-claude/thinking/examples/streaming-thinking-summaries">
    Show a summary of Claude’s thinking as it arrives, and then the answer.
  </Card>

  <Card title="Build an agent that thinks across tool calls" icon="graduation-cap" href="https://platform.claude.com/docs/en/build-with-claude/thinking/examples/think-with-tools-across-turns">
    Build a small inventory agent that reasons between tool calls and keeps its reasoning from one turn to the next.
  </Card>

  <Card title="Reminding a quiet agent to send progress updates" icon="message" href="https://platform.claude.com/docs/en/build-with-claude/thinking/examples/reminding-a-quiet-agent-to-send-progress-updates">
    Count silent tool-calling steps, and send a turn-scoped system message that asks Claude for an update.
  </Card>

  <Card title="Comparing effort levels" icon="chart" href="https://platform.claude.com/docs/en/build-with-claude/thinking/examples/comparing-effort-levels">
    Send one prompt at every effort level and compare tokens and time.
  </Card>

  <Card title="Reading the requests of a Messages API tool loop" icon="code" href="https://platform.claude.com/docs/en/build-with-claude/thinking/examples/reading-the-requests-of-a-tool-loop">
    Follow the two requests and responses behind one tool call, field by field.
  </Card>

  <Card title="Work with thinking blocks" icon="book" href="https://platform.claude.com/cookbook/extended-thinking-extended-thinking">
    Use adaptive thinking, read and stream Claude’s reasoning, and count the tokens that it takes.
  </Card>

  <Card title="Use thinking with tools" icon="book" href="https://platform.claude.com/cookbook/extended-thinking-extended-thinking-with-tool-use">
    Combine adaptive thinking with one or several tool calls, and pass thinking blocks back correctly.
  </Card>
</CardGroup>
