---
title: Progress updates reference
url: https://platform.claude.com/docs/en/build-with-claude/thinking/progress-updates/reference
description: Which models write progress updates, where the blocks sit, how they stream, and how to handle responses that stop early.
featureMetadata:
  status: beta
  betaHeader: thinking-display-updates-2026-08-18
  zdr:
    eligibility: eligible
    note: Restrictions apply to [Covered Models](https://platform.claude.com/docs/en/manage-claude/api-and-data-retention#model-specific-data-retention-requirements).
  supportedModels:
    - claude-fable-5-2
    - claude-mythos-5-2
    - claude-fable-5-1
    - claude-mythos-5-1
    - claude-fable-5
    - claude-opus-5-6
    - claude-opus-5-5
    - claude-sonnet-5-6
    - claude-sonnet-5-5
  supportedPlatforms:
    Claude API: beta
    Amazon Bedrock: beta
    Amazon Bedrock (bedrock-runtime):
      availability: beta
      note: Send the beta in the `anthropic_beta` array of the request body.
    Claude Platform on AWS: beta
    Claude Models on Google Cloud (Anthropic managed): beta
    Claude Models on Google Cloud (Google managed): beta
    Microsoft Foundry: beta
---

## Models

The [supported models](https://platform.claude.com/docs/en/build-with-claude/thinking/progress-updates#feature-availability) write progress updates as `thinking` blocks. Other models write such notes as `text` blocks.

On Claude Opus 5.6, Claude Sonnet 5.6, and Claude Sonnet 5.5, notes longer than a sentence or two are progress updates, and shorter remarks stay `text`.

## Settings that return the text

The default `display` value on these models is `"omitted"`, which leaves progress update blocks empty. [Display values](https://platform.claude.com/docs/en/build-with-claude/thinking/reference/configuration#display-values), in Thinking configuration, lists the text that each value returns.

* With `display: "updates"` and the `thinking-display-updates-2026-08-18` beta, every `thinking` block that has text is a progress update.
* With `type: "between_tools"` on Claude Sonnet 5.5, the same holds with no beta, and there are no reasoning blocks.
* With `display: "summarized"`, updates have text, and nothing tells them from reasoning.
* With `display: "titles"`, an update block has at most one [thinking title](https://platform.claude.com/docs/en/build-with-claude/thinking/titles).

Without the beta, `"updates"` returns the same 400 `invalid_request_error` as an unknown value. To send the beta on a cloud platform, see [Beta headers](https://platform.claude.com/docs/en/api/beta-headers).

## Block placement

* An update is its own `thinking` block, with its own signature.
* It comes right before the `tool_use` or `server_tool_use` block that it introduces, after any reasoning block.
* Each tool call has at most 1 update before it, and Claude can skip any of them.
* Updates appear with or without [interleaved thinking](https://platform.claude.com/docs/en/build-with-claude/thinking/interleaved), and a response can have both.
* An update block can be empty with any `display` value. Show nothing for it.

```json Response wrap
{
  "content": [
    {
      "type": "thinking",
      "thinking": "",
      "signature": "EqMBCkYICxIM..."
    },
    {
      "type": "thinking",
      "thinking": "Tokens in auth.py last an hour. Checking whether session.py refreshes them.",
      "signature": "Es8CCkYICxIM..."
    },
    {
      "type": "tool_use",
      "id": "toolu_01A09q90qw90lq917835lq9",
      "name": "read_file",
      "input": { "path": "session.py" }
    }
  ]
}
```

## Text and billing

* The text is a summary of the note, normally a sentence or two. Don’t depend on its length.
* A block that you send back gives Claude the full note.
* The note counts toward `usage.output_tokens` at its full length. It isn’t part of `thinking_tokens`.
* When Claude has to show exact text during a turn, such as code, give it a tool that sends the user a message.

## Streaming

An update streams as `thinking_delta` events, then a `signature_delta`, before the tool call’s block opens. With `"updates"`, treat a block as an update once one of its deltas has text. A pause of several seconds before an update is normal.

```sse Stream with display updates wrap
event: content_block_start
data: {"type":"content_block_start","index":1,"content_block":{"type":"thinking","thinking":"","signature":""}}

event: content_block_delta
data: {"type":"content_block_delta","index":1,"delta":{"type":"thinking_delta","thinking":"Tokens in auth.py last an hour. Checking whether session.py refreshes them."}}

event: content_block_delta
data: {"type":"content_block_delta","index":1,"delta":{"type":"signature_delta","signature":"Es8CCkYICxIM..."}}

event: content_block_stop
data: {"type":"content_block_stop","index":1}

event: content_block_start
data: {"type":"content_block_start","index":2,"content_block":{"type":"tool_use","id":"toolu_01A09q90qw90lq917835lq9","name":"read_file","input":{}}}
```

## Responses that stop early

A response can stop on `max_tokens`, `model_context_window_exceeded`, or `stop_sequence` shortly after a tool call or result. Its last block can then be an update that stands in for the unfinished work. With [Resumable Messages](https://platform.claude.com/docs/en/build-with-claude/resumption) turned on, it has no such block.

* With `"updates"` or `"summarized"`, its text is exactly `This part of the response was interrupted before it finished.` With `"titles"`, it’s the same text followed by a newline. With `"omitted"`, it’s empty.
* To continue, send the assistant message back unchanged, and add a `user` message with a `tool_result` for each `tool_use` block in it.

## How often Claude writes them

Claude writes fewer updates at higher [effort](https://platform.claude.com/docs/en/build-with-claude/effort) and in long chains of tool calls. Ask for them in the system prompt or follow [Reminding a quiet agent to send progress updates](https://platform.claude.com/docs/en/build-with-claude/thinking/examples/reminding-a-quiet-agent-to-send-progress-updates).

## More on progress updates

<CardGroup cols={2}>
  <Card title="Progress updates" icon="message" href="https://platform.claude.com/docs/en/build-with-claude/thinking/progress-updates">
    Show the short notes that Claude writes between tool calls, and keep its reasoning hidden.
  </Card>
</CardGroup>

## Examples

<CardGroup cols={2}>
  <Card title="Reminding a quiet agent to send progress updates" icon="message" href="https://platform.claude.com/docs/en/build-with-claude/thinking/examples/reminding-a-quiet-agent-to-send-progress-updates">
    Count silent tool-calling steps, and send a turn-scoped system message that asks Claude for an update.
  </Card>
</CardGroup>