---
title: Thinking blocks
url: https://platform.claude.com/docs/en/build-with-claude/thinking/reference/blocks
description: The thinking and redacted thinking blocks in a response, their summaries and signatures, how they stream, and how to send them back.
featureMetadata:
  status: stable
  zdr:
    eligibility: eligible
    note: Restrictions apply to [Covered Models](https://platform.claude.com/docs/en/manage-claude/api-and-data-retention#model-specific-data-retention-requirements).
  supportedModels:
    - claude-fable-5-2
    - claude-mythos-5-2
    - claude-fable-5-1
    - claude-mythos-5-1
    - claude-fable-5
    - claude-mythos-5
    - claude-mythos-preview
    - claude-opus-5-6
    - claude-opus-5-5
    - claude-opus-5
    - claude-sonnet-5-6
    - claude-sonnet-5-5
    - claude-sonnet-5
    - claude-haiku-5-5
    - claude-haiku-4-5-20251001
    - claude-opus-4-8
    - claude-opus-4-7
    - claude-opus-4-6
    - claude-sonnet-4-6
    - claude-opus-4-5-20251101
  supportedPlatforms:
    Claude API: stable
    Amazon Bedrock: stable
    Amazon Bedrock (bedrock-runtime): stable
    Claude Platform on AWS: stable
    Claude Models on Google Cloud (Anthropic managed): stable
    Claude Models on Google Cloud (Google managed): stable
    Microsoft Foundry: stable
---

## Block fields

(See `thinking_block` on `messages` in [the API reference](https://platform.claude.com/docs/en/api/messages#thinking_block).)

* When Claude thinks, thinking blocks come first in `content`, ahead of `text` and `tool_use` blocks. With server tools, more can follow a tool result in the same response.
* A response can have no thinking blocks, one, or several in a row.
* A block holds either reasoning or one [progress update](https://platform.claude.com/docs/en/build-with-claude/thinking/progress-updates).
* `thinking` can be an empty string with any `display` value. The block is still valid if it has a signature.

## Summaries

With `display` set to `"summarized"`, `thinking` holds a summary, not the raw thinking.

* A different model writes the summary, and the thinking model never receives it.
* The summary keeps the key ideas. Depending on the model, it streams while Claude thinks or [arrives after the reasoning ends](https://platform.claude.com/docs/en/build-with-claude/thinking/reference/blocks#summaries-that-dont-stream).
* On Claude Opus 4.6, Claude Sonnet 4.6, Claude Opus 4.5, and Claude Haiku 4.5, the first few lines are more detailed than the rest.
* Output tokens count the full thinking, not the summary. [Thinking pricing](https://platform.claude.com/docs/en/build-with-claude/thinking/pricing#how-usage-is-counted) shows the usage fields.

## Signatures

`signature` holds the full thinking, encrypted. The API uses it to verify that Claude wrote the block and to restore the reasoning on later requests.

* It’s opaque, so don’t parse it or depend on its length.
* It’s the same for every `display` value.
* It works across platforms. Blocks from some models work only in the account that produced them or a linked one, as [Preserved thinking](https://platform.claude.com/docs/en/build-with-claude/preserved-thinking) describes.

## Redacted thinking blocks

When part of the reasoning is redacted for safety, the API can return a `redacted_thinking` block, with encrypted data and no text.

(See `redacted_thinking_block` on `messages` in [the API reference](https://platform.claude.com/docs/en/api/messages#redacted_thinking_block).)

Send it back like any thinking block. Code that keeps only blocks of type `thinking` drops these with no warning, which breaks the turn. A redacted block isn’t the same as an empty `thinking` block from `display: "omitted"`.

## Send thinking blocks back

Add the response’s `content` to `messages` as one assistant message, unchanged.

| Case | Rule |
| ----- | ----- |
| Returning tool results | Required. Send every thinking block of the turn in progress. |
| A later user turn | Recommended. The API keeps or strips blocks by model and bills only the ones that it keeps. |
| Leaving out earlier turns’ thinking | Allowed outside a tool loop, but not for a block between two that you keep |
| Editing, reordering, or dropping part of a run of blocks | 400 error |
| Text added to an empty block | Ignored |
| An assistant message with no thinking block | Valid with adaptive thinking, including history from a model or setting that didn’t think |
| A thinking block in a `user` message | 400 error |
| `cache_control` on a thinking block | 400 error |
| A request that ends with a thinking block | 400 error |
| A block that `max_tokens` cut off, with a `user` message after it | Accepted |
| Blocks from another model | Send them. The API drops the ones that the model can’t read, with no charge. Stripping them yourself also loses a [fallback credit](https://platform.claude.com/docs/en/build-with-claude/fallback-credit). |

On models with [preserved thinking](https://platform.claude.com/docs/en/build-with-claude/preserved-thinking), a block is also tied to the system prompt, tools, and messages before it. [Prefix checks on thinking blocks](https://platform.claude.com/docs/en/build-with-claude/preserved-thinking/prefix-checks#what-counts-as-an-edit) says what counts as a change, and [Which model switches keep the reasoning](https://platform.claude.com/docs/en/build-with-claude/preserved-thinking#which-model-switches-keep-reasoning) lists which models read each other’s blocks.

## Streaming

A thinking block opens with an empty `thinking` string, streams `thinking_delta` events, sends one `signature_delta`, and closes. A `redacted_thinking` block arrives whole in `content_block_start`, and an [estimated token count](https://platform.claude.com/docs/en/build-with-claude/thinking/reference/blocks#showing-progress) can follow it. [Event types](https://platform.claude.com/docs/en/build-with-claude/streaming#event-types) has the order of all events.

(See `thinking_delta` on `messages` in [the API reference](https://platform.claude.com/docs/en/api/messages#thinking_delta).)

(See `signature_delta` on `messages` in [the API reference](https://platform.claude.com/docs/en/api/messages#signature_delta).)

| `display` | `thinking_delta` events carry |
| ----- | ----- |
| `"summarized"` | The summary text, which on some models [arrives after the reasoning ends](https://platform.claude.com/docs/en/build-with-claude/thinking/reference/blocks#summaries-that-dont-stream) |
| `"omitted"` | An empty string, in at least one event |
| `"updates"` | Text in progress update blocks, and an empty string in reasoning blocks |
| `"titles"` | One [thinking title](https://platform.claude.com/docs/en/build-with-claude/thinking/titles) in each event that has text |

```sse Stream with display summarized wrap
event: content_block_start
data: {"type":"content_block_start","index":0,"content_block":{"type":"thinking","thinking":"","signature":""}}

event: content_block_delta
data: {"type":"content_block_delta","index":0,"delta":{"type":"thinking_delta","thinking":"Compare both orders, then add tax."}}

event: content_block_delta
data: {"type":"content_block_delta","index":0,"delta":{"type":"signature_delta","signature":"EqQBCgIYAhIM1gbcDa9GJwZA2b..."}}

event: content_block_stop
data: {"type":"content_block_stop","index":0}

event: content_block_start
data: {"type":"content_block_start","index":1,"content_block":{"type":"text","text":""}}
```

* Build the final message with the SDK’s helper, so that each block keeps its signature. [Get the final message without handling events](https://platform.claude.com/docs/en/build-with-claude/streaming#get-the-final-message-without-handling-events) names the helper for each language.
* Thinking text can arrive in large chunks between smaller ones, because the stream processes content in batches.
* An empty `thinking_delta` can arrive in a block that also carries text, so it doesn’t mean that the block is empty.

## Summaries that don’t stream

On Claude Opus 5.6 and Claude Sonnet 5.6, each `thinking` block’s summary arrives after the reasoning in that block ends. No request setting makes it stream while Claude thinks.

If you stream with `display: "summarized"`, expect a pause with no text, then the summary in `thinking_delta` events. The rest of the response streams as usual, including [progress updates](https://platform.claude.com/docs/en/build-with-claude/thinking/progress-updates).

### Show progress while Claude thinks

To show what Claude is working on, request [thinking titles](https://platform.claude.com/docs/en/build-with-claude/thinking/titles) in place of summaries.

To show how much Claude has thought so far, stream an estimated token count (in beta). Send the `thinking-token-count-2026-05-13` beta header ([how to send it on cloud platforms](https://platform.claude.com/docs/en/api/beta-headers#beta-features-on-other-platforms)). It adds an `estimated_tokens` field to `thinking_delta` events:

```sse Output wrap
event: content_block_delta
data: {"type":"content_block_delta","index":0,"delta":{"type":"thinking_delta","thinking":"","estimated_tokens":150}}
```

Each value is the approximate number of reasoning tokens since the last estimate, or `null` if the event has no estimate. Add the values for a running total. For billed tokens, read `usage` instead. If you build blocks from the stream yourself, allow for these events in `redacted_thinking` blocks, which have no text field.

Estimates arrive at irregular intervals, so a pause doesn’t mean that the response has stalled. On Claude Opus 5.6 and Claude Sonnet 5.6, you get them with any display value. On other models, you get them with any value except `"summarized"`.

### Avoid timeouts while Claude thinks

While Claude thinks, the API keeps the stream open with events that carry no text, such as empty `thinking_delta` events. If your client or proxy times out while it waits for text, reset its timer on every event or raise its timeout.

If you use the LiteLLM gateway, its OpenAI-format routes, such as `/chat/completions`, drop the empty events. Long thinking can then cause a timeout, even if you never show summaries. To avoid it, do one of the following:

* Raise your client’s timeout.
* Use LiteLLM’s `/v1/messages` route.
* On a LiteLLM proxy, set `sse_keepalive_ping_interval_seconds` to `15` under `litellm_settings` in its configuration file.

### Handle a missing summary

A [summary that doesn’t stream](https://platform.claude.com/docs/en/build-with-claude/thinking/reference/blocks#summaries-that-dont-stream) arrives after the reasoning ends. If a refusal, an error, or a limit such as `max_tokens` cuts the reasoning off, the block has no summary. That’s true for both streaming and non-streaming requests. To handle those cases, see [Stop reasons and fallback](https://platform.claude.com/docs/en/build-with-claude/handling-stop-reasons) and [Error events](https://platform.claude.com/docs/en/build-with-claude/streaming#error-events).

A summary can also be missing from a response that ends normally, so always allow for an empty `thinking` field. If the block has a signature, [send it back](https://platform.claude.com/docs/en/build-with-claude/thinking/reference/blocks#send-thinking-blocks-back) as usual.

## More on thinking

<CardGroup cols={2}>
  <Card title="Thinking" icon="brain" href="https://platform.claude.com/docs/en/build-with-claude/thinking">
    Let Claude reason through a problem before it answers, and choose how much of that reasoning you see.
  </Card>

  <Card title="Pricing" icon="coins" href="https://platform.claude.com/docs/en/build-with-claude/thinking/pricing">
    How thinking tokens are billed, where the response reports them, and how to limit what thinking costs.
  </Card>

  <Card title="Troubleshooting" icon="tool" href="https://platform.claude.com/docs/en/build-with-claude/thinking-troubleshooting">
    Fix empty or missing thinking blocks, cut-off answers, lost cache hits, and errors about thinking blocks.
  </Card>

  <Card title="FAQ" icon="help" href="https://platform.claude.com/docs/en/build-with-claude/thinking/faq">
    Short answers about what thinking shows, what it costs, and what to store and send back.
  </Card>
</CardGroup>

## More reference

<CardGroup cols={2}>
  <Card title="Thinking configuration" icon="file" href="https://platform.claude.com/docs/en/build-with-claude/thinking/reference/configuration">
    The `thinking` field, what each model does with each value, display defaults, and the limits that apply with thinking.
  </Card>

  <Card title="Thinking with tool use" icon="file" href="https://platform.claude.com/docs/en/build-with-claude/thinking/reference/tool-use">
    How thinking works in a tool loop, with the blocks to send back, changes during a turn, tool choice, and where thinking appears.
  </Card>

  <Card title="Thinking context and caching" icon="file" href="https://platform.claude.com/docs/en/build-with-claude/thinking/reference/context-and-caching">
    Which earlier thinking blocks each model keeps, how thinking counts against the context window, and what invalidates the prompt cache.
  </Card>
</CardGroup>

## Examples

<CardGroup cols={2}>
  <Card title="Streaming thinking summaries" icon="lightbulb" href="https://platform.claude.com/docs/en/build-with-claude/thinking/examples/streaming-thinking-summaries">
    Show a summary of Claude’s thinking as it arrives, and then the answer.
  </Card>

  <Card title="Build an agent that thinks across tool calls" icon="graduation-cap" href="https://platform.claude.com/docs/en/build-with-claude/thinking/examples/think-with-tools-across-turns">
    Build a small inventory agent that reasons between tool calls and keeps its reasoning from one turn to the next.
  </Card>
</CardGroup>