---
title: Thinking configuration
url: https://platform.claude.com/docs/en/build-with-claude/thinking/reference/configuration
description: The thinking field, what each model does with each value, display defaults, and the limits that apply with thinking.
featureMetadata:
  status: stable
  zdr:
    eligibility: eligible
    note: Restrictions apply to [Covered Models](https://platform.claude.com/docs/en/manage-claude/api-and-data-retention#model-specific-data-retention-requirements).
  supportedModels:
    - claude-fable-5-2
    - claude-mythos-5-2
    - claude-fable-5-1
    - claude-mythos-5-1
    - claude-fable-5
    - claude-mythos-5
    - claude-mythos-preview
    - claude-opus-5-6
    - claude-opus-5-5
    - claude-opus-5
    - claude-sonnet-5-6
    - claude-sonnet-5-5
    - claude-sonnet-5
    - claude-haiku-5-5
    - claude-haiku-4-5-20251001
    - claude-opus-4-8
    - claude-opus-4-7
    - claude-opus-4-6
    - claude-sonnet-4-6
    - claude-opus-4-5-20251101
  supportedPlatforms:
    Claude API: stable
    Amazon Bedrock: stable
    Amazon Bedrock (bedrock-runtime): stable
    Claude Platform on AWS: stable
    Claude Models on Google Cloud (Anthropic managed): stable
    Claude Models on Google Cloud (Google managed): stable
    Microsoft Foundry: stable
---

## Request field

(See `create.thinking` on `messages/create` in [the API reference](https://platform.claude.com/docs/en/api/messages/create#create.thinking).)

| `type` | What it does | Other fields |
| ----- | ----- | ----- |
| `"adaptive"` | [Adaptive thinking](https://platform.claude.com/docs/en/build-with-claude/thinking/adaptive). Claude determines whether and how much to think. | `display`, `block_binding` |
| `"disabled"` | No thinking. See [Turn off thinking](https://platform.claude.com/docs/en/build-with-claude/thinking/turn-off). | None |
| `"between_tools"` | No up-front thinking. Progress updates come back with text. | None |
| `"enabled"` | [Extended thinking](https://platform.claude.com/docs/en/build-with-claude/extended-thinking), which is deprecated. Claude thinks against a token budget. | `budget_tokens` (required), `display`, `block_binding` |

`block_binding` is part of [preserved thinking](https://platform.claude.com/docs/en/build-with-claude/preserved-thinking) and needs the `thinking-binding-controls-2026-08-01` beta. [Prefix checks on thinking blocks](https://platform.claude.com/docs/en/build-with-claude/preserved-thinking/prefix-checks#preserved-thinking-controls) lists its values.

## Thinking types by model

“At `high` or lower” means that the request works at `low`, `medium`, and `high` effort and returns a 400 error at `xhigh` or `max`.

| Model | No `thinking` field | `"adaptive"` | `"disabled"` | `"enabled"` |
| ----- | ----- | ----- | ----- | ----- |
| [Fable 5.2](https://platform.claude.com/docs/en/models/fable-5-2/overview) | Adaptive | Adaptive | 400 error | 400 error |
| [Mythos 5.2](https://platform.claude.com/docs/en/models/mythos-5-2/overview) | Adaptive | Adaptive | 400 error | 400 error |
| [Opus 5.6](https://platform.claude.com/docs/en/models/opus-5-6/overview) | Adaptive | Adaptive | 400 error | 400 error |
| [Sonnet 5.6](https://platform.claude.com/docs/en/models/sonnet-5-6/overview) | Adaptive | Adaptive | 400 error | 400 error |
| [Opus 5.5](https://platform.claude.com/docs/en/models/opus-5-5/overview) | Adaptive | Adaptive | 400 error | 400 error |
| [Sonnet 5.5](https://platform.claude.com/docs/en/models/sonnet-5-5/overview) | Adaptive | Adaptive | 400 error | 400 error |
| [Haiku 5.5](https://platform.claude.com/docs/en/models/haiku-5-5/overview) | Adaptive | Adaptive | Off, at `high` or lower | 400 error |
| [Fable 5.1](https://platform.claude.com/docs/en/models/fable-5-1/overview) | Adaptive | Adaptive | 400 error | 400 error |
| [Mythos 5.1](https://platform.claude.com/docs/en/models/mythos-5-1/overview) | Adaptive | Adaptive | 400 error | 400 error |
| [Fable 5](https://platform.claude.com/docs/en/models/fable-5/overview) | Adaptive | Adaptive | 400 error | 400 error |
| [Mythos 5](https://platform.claude.com/docs/en/models/mythos-5/overview) | Adaptive | Adaptive | 400 error | 400 error |
| Mythos Preview | Adaptive | Adaptive | 400 error | Extended |
| [Opus 5](https://platform.claude.com/docs/en/models/opus-5/overview) | Adaptive | Adaptive | Off, at `high` or lower | 400 error |
| [Sonnet 5](https://platform.claude.com/docs/en/models/sonnet-5/overview) | Adaptive | Adaptive | Off | 400 error |
| [Opus 4.8](https://platform.claude.com/docs/en/models/opus-4-8/overview) | Off | Adaptive | Off | 400 error |
| [Opus 4.7](https://platform.claude.com/docs/en/models/opus-4-7/overview) | Off | Adaptive | Off | 400 error |
| [Opus 4.6](https://platform.claude.com/docs/en/models/opus-4-6/overview) | Off | Adaptive | Off | Extended, deprecated |
| [Sonnet 4.6](https://platform.claude.com/docs/en/models/sonnet-4-6/overview) | Off | Adaptive | Off | Extended, deprecated |
| [Opus 4.5](https://platform.claude.com/docs/en/models/opus-4-5/overview) | Off | 400 error | Off | Extended |
| [Haiku 4.5](https://platform.claude.com/docs/en/models/haiku-4-5/overview) | Off | 400 error | Off | Extended |

Only Claude Sonnet 5.5 accepts `"between_tools"`, which turns off up-front thinking at `high` or lower. Every other model returns a 400 error for it.

Where a model accepts both `"adaptive"` and `"enabled"`, use `"adaptive"`. On a model that thinks by default, sending `{"type": "adaptive"}` is the same as leaving the field out, for behavior and for caching.

To check a model in code, read [`capabilities.thinking.types`](https://platform.claude.com/docs/en/models/overview#using-the-models-api) from the Models API. Read each key by itself. A supported value can still be rejected for another reason, such as the effort level.

## Display values

`display` sets which text the thinking blocks hold. It doesn’t change what Claude generates, what you’re billed, or the signature, and you can change it between requests.

| Value | Reasoning blocks | Progress update blocks | Beta header |
| ----- | ----- | ----- | ----- |
| `"summarized"` | Summary text | Summary text, with nothing that tells it from reasoning | None |
| `"omitted"` | Empty | Empty | None |
| `"updates"` | Empty | Summary text | `thinking-display-updates-2026-08-18` |
| `"titles"` | Zero or more [thinking titles](https://platform.claude.com/docs/en/build-with-claude/thinking/titles), if you stream | At most one title | `thinking-display-titles-2026-12-01` |

* With `"omitted"`, a stream sends no thinking text, so the answer starts sooner.
* `display` with `"disabled"` or `"between_tools"` returns a 400 error.
* When Claude skips thinking, there’s no block, whatever the value.
* A plain Ruby hash takes `display:`, and the typed Ruby class spells it `display_`.

## Display defaults by model

| Default | Models |
| ----- | ----- |
| `"omitted"` | Claude Fable 5.2, Claude Mythos 5.2, Claude Opus 5.6, Claude Sonnet 5.6, Claude Opus 5.5, Claude Sonnet 5.5, Claude Haiku 5.5, Claude Fable 5.1, Claude Mythos 5.1, Claude Fable 5, Claude Mythos 5, Claude Mythos Preview, Claude Opus 5, Claude Sonnet 5, Claude Opus 4.8, Claude Opus 4.7 |
| `"summarized"` | Claude Opus 4.6, Claude Sonnet 4.6, Claude Opus 4.5, Claude Haiku 4.5 |

## Thinking and effort

`thinking` sets whether Claude thinks in thinking blocks. [Effort](https://platform.claude.com/docs/en/build-with-claude/effort), at `output_config.effort`, sets how much work goes into the whole response.

| Goal | Change |
| ----- | ----- |
| Lower cost or latency | Lower effort. It scales down the whole response, thinking included. |
| More frequent or deeper thinking | Raise effort, then [steer thinking from the prompt](https://platform.claude.com/docs/en/build-with-claude/thinking/adaptive#steer-thinking-from-the-prompt). |
| No thinking text in responses | Set `display` to `"omitted"`. |
| A hard limit on output | Set `max_tokens`. |
| A target for a whole agent loop | Set a [task budget](https://platform.claude.com/docs/en/build-with-claude/task-budgets). |

## Output limit

`max_tokens` covers thinking and text together, and Claude doesn’t write past it. In a tool loop, each request has its own limit. A request with [server tools](https://platform.claude.com/docs/en/agents-and-tools/tool-use/server-tools) can call the model more than once, so its `usage.output_tokens` can be higher than `max_tokens`. The following table lists each model’s maximum, and [extended output](https://platform.claude.com/docs/en/build-with-claude/batch-processing#extended-output-beta) raises it in batches.

| Model | Max output tokens | Batches beta ceiling |
| :---- | :---- | :---- |
| Claude Fable 5.2 | 128K | — |
| Claude Mythos 5.2 | 128K | — |
| Claude Fable 5.1 | 128K | — |
| Claude Mythos 5.1 | 128K | — |
| Claude Fable 5 | 128K | — |
| Claude Mythos 5 | 128K | — |
| Claude Mythos Preview | 128K | Not available |
| Claude Opus 5.6 | 128K | Not available |
| Claude Opus 5.5 | 128K | 300K |
| Claude Opus 5 | 128K | 300K |
| Claude Opus 4.8 | 128K | 300K |
| Claude Opus 4.7 | 128K | 300K |
| Claude Opus 4.6 | 128K | 300K |
| Claude Opus 4.5 | 64K | Not available |
| Claude Sonnet 5.6 | 128K | Not available |
| Claude Sonnet 5.5 | 128K | 300K |
| Claude Sonnet 5 | 128K | 300K |
| Claude Sonnet 4.6 | 128K | 300K |
| Claude Haiku 5.5 | 128K | 300K |
| Claude Haiku 4.5 | 64K | Not available |

With [Resumable Messages](https://platform.claude.com/docs/en/build-with-claude/resumption) turned on, an unfinished `thinking` block is left out of `content`, has no signature, and can’t be sent back. Only the token continues it.

## Long requests

Expect longer response times when Claude thinks. A request with more than about 32,000 tokens of thinking can hit timeouts and connection limits, so use [batch processing](https://platform.claude.com/docs/en/build-with-claude/batch-processing) for it. The SDK can also refuse a large `max_tokens` value without streaming, although the API has no such rule. The following table has the threshold for each SDK, and [Long requests](https://platform.claude.com/docs/en/api/errors#long-requests) shows how to get one complete message from a stream.

| SDK | Refuses when | Raises |
| ----- | ----- | ----- |
| Python | `max_tokens` is over 21,333 | `ValueError` |
| TypeScript | `max_tokens` is over 21,333 | `AnthropicError` |
| Go | `MaxTokens` is over 21,333 | An error |
| Ruby | `max_tokens` is over 21,333 | `ArgumentError` |
| Rust | `max_tokens` is over 21,333 | An error |
| C#, Java, PHP, and the CLI | Never, for the models in [Claude models](https://platform.claude.com/docs/en/models/overview) | Nothing. The request runs until its timeout |

## Sampling parameters

| API version | Models | `temperature` | `top_p` | `top_k` |
| ----- | ----- | ----- | ----- | ----- |
| `2026-10-21` | All | None | None | None |
| `2023-06-01` | Claude 4.7 and later models, Claude Mythos Preview | Only 1 | Only 0.99 | None |
| `2023-06-01` | Claude Opus 4.6, Claude Sonnet 4.6, Claude Opus 4.5, Claude Haiku 4.5, with thinking | Only 1 | 0.95–1 | None |
| `2023-06-01` | The same four models, without thinking | 0–1 | 0–1 | 0 or more |

Any other value returns a 400 error. On Claude 4.7 and later models, a `top_p` of 1 returns the error, although the field’s description allows 0.99 or more.

A request that has both `temperature` and `top_p` returns a 400 error on every model in the table, even at the defaults. `top_k` can be combined with either one.

## Other request fields

| Field | With thinking |
| ----- | ----- |
| `temperature`, `top_p`, `top_k` | Not accepted in API version `2026-10-21`. For earlier versions, see [Sampling parameters](https://platform.claude.com/docs/en/build-with-claude/thinking/reference/configuration#sampling-parameters). |
| A final `assistant` message | Claude 4.6 and later models and Claude Mythos Preview reject [prefill](https://platform.claude.com/docs/en/build-with-claude/working-with-messages#putting-words-in-claudes-mouth). On other models, the API serves a prefilled request with thinking off. |
| `stop_sequences` | Matched only outside thinking. A sequence that Claude writes while it thinks doesn’t end the response. |
| `tool_choice` | See [Tool choice](https://platform.claude.com/docs/en/build-with-claude/thinking/reference/tool-use#tool-choice) in Thinking with tool use. |
| `output_config.format` | Works. The text block holds only the JSON, so thinking is where Claude works out the answer. |
| `context_management` | [Thinking block clearing](https://platform.claude.com/docs/en/build-with-claude/context-editing#thinking-block-clearing) returns a 400 error when thinking is off. |
| `compaction`, or a `compact_20260112` edit | The summary call uses the request’s `thinking`, within `max_tokens`. See [Compaction on demand](https://platform.claude.com/docs/en/build-with-claude/compaction-on-demand) and [Compaction at a token threshold](https://platform.claude.com/docs/en/build-with-claude/compaction-threshold). |
| The advisor tool in `tools` | `thinking` applies to the executor only. See [Advisor tool](https://platform.claude.com/docs/en/agents-and-tools/tool-use/advisor-tool). |
| `thread` | `thinking` is fixed for a [message thread](https://platform.claude.com/docs/en/build-with-claude/message-threads#what-to-send), apart from `display` and `block_binding`. |
| `fallbacks` | See [Server-side fallback requests](https://platform.claude.com/docs/en/build-with-claude/refusals-and-fallback/server-side-fallback/requests) for the type that each fallback model uses. |
| `cache_control` | See [Prompt caching](https://platform.claude.com/docs/en/build-with-claude/thinking/reference/context-and-caching#prompt-caching) in Thinking context and caching. |

## Other endpoints

* **OpenAI SDK compatibility:** `"adaptive"` returns a 400 error there. [OpenAI SDK compatibility](https://platform.claude.com/docs/en/cli-sdks-libraries/libraries/openai-sdk#thinking-support) lists the values that work.

## Managed Agents

Managed Agents sets the thinking configuration, and an agent has no `thinking` field. It uses adaptive thinking, except on Claude 4.5 models, where it uses extended thinking with a fixed budget that you can’t change. A session’s `agent.thinking` event signals progress and carries no thinking text.

## More on thinking

<CardGroup cols={2}>
  <Card title="Thinking" icon="brain" href="https://platform.claude.com/docs/en/build-with-claude/thinking">
    Let Claude reason through a problem before it answers, and choose how much of that reasoning you see.
  </Card>

  <Card title="Pricing" icon="coins" href="https://platform.claude.com/docs/en/build-with-claude/thinking/pricing">
    How thinking tokens are billed, where the response reports them, and how to limit what thinking costs.
  </Card>

  <Card title="Troubleshooting" icon="tool" href="https://platform.claude.com/docs/en/build-with-claude/thinking-troubleshooting">
    Fix empty or missing thinking blocks, cut-off answers, lost cache hits, and errors about thinking blocks.
  </Card>

  <Card title="FAQ" icon="help" href="https://platform.claude.com/docs/en/build-with-claude/thinking/faq">
    Short answers about what thinking shows, what it costs, and what to store and send back.
  </Card>
</CardGroup>

## More reference

<CardGroup cols={2}>
  <Card title="Thinking blocks" icon="file" href="https://platform.claude.com/docs/en/build-with-claude/thinking/reference/blocks">
    The thinking and redacted thinking blocks in a response, their summaries and signatures, how they stream, and how to send them back.
  </Card>

  <Card title="Thinking with tool use" icon="file" href="https://platform.claude.com/docs/en/build-with-claude/thinking/reference/tool-use">
    How thinking works in a tool loop, with the blocks to send back, changes during a turn, tool choice, and where thinking appears.
  </Card>

  <Card title="Thinking context and caching" icon="file" href="https://platform.claude.com/docs/en/build-with-claude/thinking/reference/context-and-caching">
    Which earlier thinking blocks each model keeps, how thinking counts against the context window, and what invalidates the prompt cache.
  </Card>
</CardGroup>

## Examples

<CardGroup cols={2}>
  <Card title="Streaming thinking summaries" icon="lightbulb" href="https://platform.claude.com/docs/en/build-with-claude/thinking/examples/streaming-thinking-summaries">
    Show a summary of Claude’s thinking as it arrives, and then the answer.
  </Card>

  <Card title="Build an agent that thinks across tool calls" icon="graduation-cap" href="https://platform.claude.com/docs/en/build-with-claude/thinking/examples/think-with-tools-across-turns">
    Build a small inventory agent that reasons between tool calls and keeps its reasoning from one turn to the next.
  </Card>
</CardGroup>