---
title: Thinking context and caching
url: https://platform.claude.com/docs/en/build-with-claude/thinking/reference/context-and-caching
description: Which earlier thinking blocks each model keeps, how thinking counts against the context window, and what invalidates the prompt cache.
featureMetadata:
  status: stable
  zdr:
    eligibility: eligible
    note: Restrictions apply to [Covered Models](https://platform.claude.com/docs/en/manage-claude/api-and-data-retention#model-specific-data-retention-requirements).
  supportedModels:
    - claude-fable-5-2
    - claude-mythos-5-2
    - claude-fable-5-1
    - claude-mythos-5-1
    - claude-fable-5
    - claude-mythos-5
    - claude-mythos-preview
    - claude-opus-5-6
    - claude-opus-5-5
    - claude-opus-5
    - claude-sonnet-5-6
    - claude-sonnet-5-5
    - claude-sonnet-5
    - claude-haiku-5-5
    - claude-haiku-4-5-20251001
    - claude-opus-4-8
    - claude-opus-4-7
    - claude-opus-4-6
    - claude-sonnet-4-6
    - claude-opus-4-5-20251101
  supportedPlatforms:
    Claude API: stable
    Amazon Bedrock: stable
    Amazon Bedrock (bedrock-runtime): stable
    Claude Platform on AWS: stable
    Claude Models on Google Cloud (Anthropic managed): stable
    Claude Models on Google Cloud (Google managed): stable
    Microsoft Foundry: stable
---

## Blocks kept by model

When you send thinking blocks back, the model sets which ones stay in the context. You don’t need to remove any yourself.

| Default | Models |
| ----- | ----- |
| Keeps thinking from all earlier turns | Claude Fable 5.2, Claude Mythos 5.2, Claude Opus 5.6, Claude Sonnet 5.6, Claude Opus 5.5, Claude Sonnet 5.5, Claude Haiku 5.5, Claude Fable 5.1, Claude Mythos 5.1, Claude Fable 5, Claude Mythos 5, Claude Mythos Preview, Claude Opus 5, Claude Sonnet 5, Claude Opus 4.8, Claude Opus 4.7, Claude Opus 4.6, Claude Sonnet 4.6, Claude Opus 4.5 |
| Keeps only the turn in progress | Claude Haiku 4.5 and, on platforms that still serve them, Claude Sonnet 4.5, Claude Opus 4.1, Claude Opus 4, and Claude Sonnet 4 |

* To change the default in either direction, use [thinking block clearing](https://platform.claude.com/docs/en/build-with-claude/context-editing#thinking-block-clearing). Clearing covers progress updates too.
* Keeping blocks allows cache hits across a conversation and has no negative effect on model performance. It uses more of the context window.
* A model that keeps only the turn in progress strips earlier blocks once you send a user message that isn’t a tool result.
* With thinking off, blocks from earlier turns can still stay in the context and be billed as input.
* A block can also be dropped after a model switch or an edit to the history. [Preserved thinking](https://platform.claude.com/docs/en/build-with-claude/preserved-thinking) has those rules.

## Context window

| Thinking from | Counts toward `max_tokens` | Uses the context window | Billed as |
| ----- | ----- | ----- | ----- |
| The current request | Yes | Yes | Output |
| Earlier requests of the turn in progress | No | Yes | Input |
| Earlier turns, on a model that keeps them | No | Yes | Input |
| Earlier turns, on a model that strips them | No | No | Not billed |

A kept block counts at the length of the full thinking, even when its `thinking` text is empty. For example, a first request on Claude Opus 5.5 had 64 input tokens and 505 output tokens, 163 of them hidden thinking. The follow-up request had 583 input tokens.

If input plus `max_tokens` is larger than the window, the API accepts the request. Generation that reaches the limit stops with a `stop_reason` of `model_context_window_exceeded`. [Context window overflow behavior](https://platform.claude.com/docs/en/build-with-claude/context-windows#context-window-overflow-behavior) lists each overflow case, and [token counting](https://platform.claude.com/docs/en/build-with-claude/token-counting) measures a conversation before you send it.

## Prompt caching

The thinking settings and the effort level are part of the prompt, so changing them changes what’s cached.

| Change between requests | Tools and system prompt | Messages |
| ----- | ----- | ----- |
| None, or a value set to its default | Kept | Kept |
| `display` | Kept | Kept |
| `thinking.type` or `budget_tokens` | Can miss, depending on the model | Miss |
| Top-level effort, on Claude Opus 5, Claude Sonnet 5, Claude Fable 5, Claude Mythos 5, and earlier models | Can miss | Can miss |
| Top-level effort, on other models | Kept | Can miss |
| [Per-message effort](https://platform.claude.com/docs/en/build-with-claude/effort-per-message), appended | Kept | Kept |
| Guidance added to the latest user message | Kept | Kept |
| A thinking block that’s dropped or cleared | Kept | Miss from that block on |

Plan as if any change to the thinking type, the budget, or the top-level effort invalidates the whole cache.

### How thinking blocks are cached

* A thinking block can’t have `cache_control`. It’s cached as part of the content before a later breakpoint.
* In a tool loop, the history is cached when you send the request that has the tool results, and that includes its thinking blocks.
* Cached thinking blocks count as input tokens when they’re read, even though you don’t see them again.
* Interleaved thinking puts blocks between tool calls, so a strip or a drop can invalidate more of the cache.
* Tasks with long thinking can outlast the 5-minute cache. The [1-hour cache duration](https://platform.claude.com/docs/en/build-with-claude/prompt-caching#1-hour-cache-duration) keeps hits across them.

### On a model that strips earlier thinking

A user message that isn’t a tool result removes all the earlier thinking blocks, so the cache misses from the first of them. Suppose you send this request.

```text As sent wrap
User:      What's the weather in Paris?
Assistant: [thinking 1] [tool_use]
User:      [tool_result, cache breakpoint]
Assistant: [thinking 2] [text]
User:      [text, cache breakpoint]
```

The API processes it as if the blocks were never there.

```text As processed wrap
User:      What's the weather in Paris?
Assistant: [tool_use]
User:      [tool_result, cache breakpoint]
Assistant: [text]
User:      [text, cache breakpoint]
```

## More on thinking

<CardGroup cols={2}>
  <Card title="Thinking" icon="brain" href="https://platform.claude.com/docs/en/build-with-claude/thinking">
    Let Claude reason through a problem before it answers, and choose how much of that reasoning you see.
  </Card>

  <Card title="Pricing" icon="coins" href="https://platform.claude.com/docs/en/build-with-claude/thinking/pricing">
    How thinking tokens are billed, where the response reports them, and how to limit what thinking costs.
  </Card>

  <Card title="Troubleshooting" icon="tool" href="https://platform.claude.com/docs/en/build-with-claude/thinking-troubleshooting">
    Fix empty or missing thinking blocks, cut-off answers, lost cache hits, and errors about thinking blocks.
  </Card>

  <Card title="FAQ" icon="help" href="https://platform.claude.com/docs/en/build-with-claude/thinking/faq">
    Short answers about what thinking shows, what it costs, and what to store and send back.
  </Card>
</CardGroup>

## More reference

<CardGroup cols={2}>
  <Card title="Thinking configuration" icon="file" href="https://platform.claude.com/docs/en/build-with-claude/thinking/reference/configuration">
    The `thinking` field, what each model does with each value, display defaults, and the limits that apply with thinking.
  </Card>

  <Card title="Thinking blocks" icon="file" href="https://platform.claude.com/docs/en/build-with-claude/thinking/reference/blocks">
    The thinking and redacted thinking blocks in a response, their summaries and signatures, how they stream, and how to send them back.
  </Card>

  <Card title="Thinking with tool use" icon="file" href="https://platform.claude.com/docs/en/build-with-claude/thinking/reference/tool-use">
    How thinking works in a tool loop, with the blocks to send back, changes during a turn, tool choice, and where thinking appears.
  </Card>
</CardGroup>

## Examples

<CardGroup cols={2}>
  <Card title="Streaming thinking summaries" icon="lightbulb" href="https://platform.claude.com/docs/en/build-with-claude/thinking/examples/streaming-thinking-summaries">
    Show a summary of Claude’s thinking as it arrives, and then the answer.
  </Card>

  <Card title="Build an agent that thinks across tool calls" icon="graduation-cap" href="https://platform.claude.com/docs/en/build-with-claude/thinking/examples/think-with-tools-across-turns">
    Build a small inventory agent that reasons between tool calls and keeps its reasoning from one turn to the next.
  </Card>
</CardGroup>