---
title: Thinking reference
url: https://platform.claude.com/docs/en/build-with-claude/thinking/reference
description: Look up the fields, rules, and limits of thinking.
---

For what thinking is and how to use it, see [Thinking](https://platform.claude.com/docs/en/build-with-claude/thinking).

<CardGroup cols={2}>
  <Card title="Thinking configuration" icon="file" href="https://platform.claude.com/docs/en/build-with-claude/thinking/reference/configuration">
    The `thinking` field, what each model does with each value, display defaults, and the limits that apply with thinking.
  </Card>

  <Card title="Thinking blocks" icon="file" href="https://platform.claude.com/docs/en/build-with-claude/thinking/reference/blocks">
    The thinking and redacted thinking blocks in a response, their summaries and signatures, how they stream, and how to send them back.
  </Card>

  <Card title="Thinking with tool use" icon="file" href="https://platform.claude.com/docs/en/build-with-claude/thinking/reference/tool-use">
    How thinking works in a tool loop, with the blocks to send back, changes during a turn, tool choice, and where thinking appears.
  </Card>

  <Card title="Thinking context and caching" icon="file" href="https://platform.claude.com/docs/en/build-with-claude/thinking/reference/context-and-caching">
    Which earlier thinking blocks each model keeps, how thinking counts against the context window, and what invalidates the prompt cache.
  </Card>

  <Card title="Progress updates reference" icon="file" href="https://platform.claude.com/docs/en/build-with-claude/thinking/progress-updates/reference">
    Which models write progress updates, where the blocks sit, how they stream, and how to handle responses that stop early.
  </Card>

  <Card title="Extended thinking reference" icon="file" href="https://platform.claude.com/docs/en/build-with-claude/extended-thinking/reference">
    Budget rules, model support, interleaving, turn structure, and caching for extended thinking.
  </Card>
</CardGroup>