---
title: Thinking with tool use
url: https://platform.claude.com/docs/en/build-with-claude/thinking/reference/tool-use
description: How thinking works in a tool loop, with the blocks to send back, changes during a turn, tool choice, and where thinking appears.
featureMetadata:
  status: stable
  zdr:
    eligibility: eligible
    note: Restrictions apply to [Covered Models](https://platform.claude.com/docs/en/manage-claude/api-and-data-retention#model-specific-data-retention-requirements).
  supportedModels:
    - claude-fable-5-2
    - claude-mythos-5-2
    - claude-fable-5-1
    - claude-mythos-5-1
    - claude-fable-5
    - claude-mythos-5
    - claude-mythos-preview
    - claude-opus-5-6
    - claude-opus-5-5
    - claude-opus-5
    - claude-sonnet-5-6
    - claude-sonnet-5-5
    - claude-sonnet-5
    - claude-haiku-5-5
    - claude-haiku-4-5-20251001
    - claude-opus-4-8
    - claude-opus-4-7
    - claude-opus-4-6
    - claude-sonnet-4-6
    - claude-opus-4-5-20251101
  supportedPlatforms:
    Claude API: stable
    Amazon Bedrock: stable
    Amazon Bedrock (bedrock-runtime): stable
    Claude Platform on AWS: stable
    Claude Models on Google Cloud (Anthropic managed): stable
    Claude Models on Google Cloud (Google managed): stable
    Microsoft Foundry: stable
---

## One assistant turn

A tool loop is one assistant turn, however many requests it takes. The turn ends when Claude gives its full response. A user message that holds tool results continues the turn.

```text One turn in two requests wrap
User:      What's the weather in Paris?
Assistant: [thinking] [tool_use: get_weather]
User:      [tool_result: 20°C, sunny]
Assistant: [thinking] [text: It's 20°C and sunny in Paris.]
```

Either `thinking` block can be missing, because Claude determines the need again for each request.

## Blocks to send back

When you return a tool result, send the assistant message whole, with every `thinking` and `redacted_thinking` block in its original order. Claude continues the same response, so it needs the reasoning that led to the call.

```json Request
{
  "messages": [
    { "role": "user", "content": "What's the weather in Paris?" },
    {
      "role": "assistant",
      "content": [
        {
          "type": "thinking",
          "thinking": "",
          "signature": "EqMBCkYICxIM..."
        },
        {
          "type": "tool_use",
          "id": "toolu_01CswdEQBMshySk6Y9DFKrfq",
          "name": "get_weather",
          "input": { "location": "Paris" }
        }
      ]
    },
    {
      "role": "user",
      "content": [
        {
          "type": "tool_result",
          "tool_use_id": "toolu_01CswdEQBMshySk6Y9DFKrfq",
          "content": "20°C, sunny"
        }
      ]
    }
  ]
}
```

| What your code does | Result |
| ----- | ----- |
| Sends the message unchanged | Claude continues from its reasoning. |
| Edits, reorders, or drops some blocks of a run | 400 error |
| Drops all the thinking blocks | Claude loses that reasoning, even when there’s no error. |
| Keeps `thinking` and drops `redacted_thinking` | The turn is incomplete and can return a 400 error. |

[Send thinking blocks back](https://platform.claude.com/docs/en/build-with-claude/thinking/reference/blocks#send-thinking-blocks-back), in Thinking blocks, has the rules for other turns. For working code, follow [Build an agent that thinks across tool calls](https://platform.claude.com/docs/en/build-with-claude/thinking/examples/think-with-tools-across-turns). The [tool runner](https://platform.claude.com/docs/en/agents-and-tools/tool-use/tool-runner) sends the blocks back for you.

## Changes during a turn

A turn runs with one thinking setting. Finish the turn, then change `thinking` for the next one.

If the setting changes between a tool call and its result, the API doesn’t return an error. It serves that request with thinking off and can strip thinking blocks that would leave the turn invalid. To confirm whether Claude thought, look for `thinking` blocks in the response. A change also makes cached messages miss.

## Tool choice

| `tool_choice` | Adaptive thinking | Extended thinking (deprecated) |
| ----- | ----- | ----- |
| `auto`, `none` | Works | Works |
| `any`, `tool` | Works, except on models that don’t support forced tool use. The response starts with the call and has no thinking block. | 400 error |

The [models that don’t support forced tool use](https://platform.claude.com/docs/en/agents-and-tools/tool-use/define-tools#forcing-tool-use) reject it on every request. To let Claude think before a call, use `auto` and say in the prompt when to call the tool. To guarantee the shape of the input or the answer, use [strict tool use](https://platform.claude.com/docs/en/agents-and-tools/tool-use/strict-tool-use) or [structured outputs](https://platform.claude.com/docs/en/build-with-claude/structured-outputs).

## Where thinking appears

| Thinking type | Before the first call | After a tool result |
| ----- | ----- | ----- |
| Adaptive | When the request calls for it | When the result calls for it, on every model that has adaptive thinking |
| Extended, deprecated | Always | Only with a beta. See [Interleaving by model](https://platform.claude.com/docs/en/build-with-claude/extended-thinking/reference#interleaving-by-model) in Extended thinking reference. |
| `"between_tools"` | No reasoning | No reasoning. Progress updates come back with text. |
| `"disabled"` | None | None |

* [Interleaved thinking](https://platform.claude.com/docs/en/build-with-claude/thinking/interleaved) changes where thinking blocks appear. Claude can chain tool calls with or without it.

* Interleaved thinking covers client tools and [server tools](https://platform.claude.com/docs/en/agents-and-tools/tool-use/server-tools). With server tools, one response can hold thinking blocks between its calls.

* Reasoning between tool calls always appears in thinking blocks on these models:

  * Claude Fable 5.2, Claude Fable 5.1, and Claude Fable 5
  * Claude Mythos 5.2, Claude Mythos 5.1, Claude Mythos 5, and Claude Mythos Preview
  * Claude Opus 5.6, Claude Opus 5.5, Claude Opus 5, Claude Opus 4.8, and Claude Opus 4.7
  * Claude Sonnet 5.6 and Claude Sonnet 5.5

* A remark from Claude before a call is a `text` block or, on some models, a [progress update](https://platform.claude.com/docs/en/build-with-claude/thinking/progress-updates/reference) in a `thinking` block.

* The first request after user input typically has most of the reasoning. A request that only processes tool results can skip thinking at any effort level, including `xhigh` and `max`.

## Limits and cost in a loop

* `max_tokens` applies to each request, so it doesn’t bound the whole turn. A [task budget](https://platform.claude.com/docs/en/build-with-claude/task-budgets) gives Claude a target for the turn.
* Thinking from earlier requests of the turn stays in the context on every model and is billed as input.
* Thinking blocks are cached with the tool results that follow them. [Prompt caching](https://platform.claude.com/docs/en/build-with-claude/thinking/reference/context-and-caching#prompt-caching), in Thinking context and caching, has the rules.

## More on thinking

<CardGroup cols={2}>
  <Card title="Thinking" icon="brain" href="https://platform.claude.com/docs/en/build-with-claude/thinking">
    Let Claude reason through a problem before it answers, and choose how much of that reasoning you see.
  </Card>

  <Card title="Pricing" icon="coins" href="https://platform.claude.com/docs/en/build-with-claude/thinking/pricing">
    How thinking tokens are billed, where the response reports them, and how to limit what thinking costs.
  </Card>

  <Card title="Troubleshooting" icon="tool" href="https://platform.claude.com/docs/en/build-with-claude/thinking-troubleshooting">
    Fix empty or missing thinking blocks, cut-off answers, lost cache hits, and errors about thinking blocks.
  </Card>

  <Card title="FAQ" icon="help" href="https://platform.claude.com/docs/en/build-with-claude/thinking/faq">
    Short answers about what thinking shows, what it costs, and what to store and send back.
  </Card>
</CardGroup>

## More reference

<CardGroup cols={2}>
  <Card title="Thinking configuration" icon="file" href="https://platform.claude.com/docs/en/build-with-claude/thinking/reference/configuration">
    The `thinking` field, what each model does with each value, display defaults, and the limits that apply with thinking.
  </Card>

  <Card title="Thinking blocks" icon="file" href="https://platform.claude.com/docs/en/build-with-claude/thinking/reference/blocks">
    The thinking and redacted thinking blocks in a response, their summaries and signatures, how they stream, and how to send them back.
  </Card>

  <Card title="Thinking context and caching" icon="file" href="https://platform.claude.com/docs/en/build-with-claude/thinking/reference/context-and-caching">
    Which earlier thinking blocks each model keeps, how thinking counts against the context window, and what invalidates the prompt cache.
  </Card>
</CardGroup>

## Examples

<CardGroup cols={2}>
  <Card title="Streaming thinking summaries" icon="lightbulb" href="https://platform.claude.com/docs/en/build-with-claude/thinking/examples/streaming-thinking-summaries">
    Show a summary of Claude’s thinking as it arrives, and then the answer.
  </Card>

  <Card title="Build an agent that thinks across tool calls" icon="graduation-cap" href="https://platform.claude.com/docs/en/build-with-claude/thinking/examples/think-with-tools-across-turns">
    Build a small inventory agent that reasons between tool calls and keeps its reasoning from one turn to the next.
  </Card>
</CardGroup>
